Loading

A Multi-index RAG pipeline

Lesson 408 min
Loading

When you have both semantic search (vector embeddings) and lexical search (BM25) working independently, the next step is combining them into a unified search pipeline. This hybrid approach leverages the strengths of both methods to deliver more accurate results.

The user question about INC-2023-Q4-011 runs through semantic and lexical search in parallel, then their results merge.

Creating a Unified Interface

Both search implementations share nearly identical APIs - they both have add_document() and search() methods that work the same way. This consistency makes it straightforward to wrap them in a single Retriever class.

VectorIndex and BM25Index each have add_document, which adds a text chunk, and "search", which returns chunks and scores.

The Retriever acts as a coordinator that forwards user queries to both indexes, collects their results, and merges them into a single ranked list.

Diagram of the Retriever: a user question goes to both the VectorIndex and the BM25Index, whose results are merged.

Reciprocal Rank Fusion

The challenge is merging results from different search methods that use different scoring systems. Vector search returns cosine similarity scores, while BM25 returns relevance scores - you can't simply combine these numbers directly.

Instead, we use a technique called Reciprocal Rank Fusion (RRF). This method focuses on the rank position of results rather than their raw scores.

VectorIndex and BM25Index result tables for the example below, each with a score column, such as 0.234 and 0.184 at rank 1.

Here's how it works with an example. Say your vector search returns sections 2, 7, and 6 in that order, while BM25 returns sections 6, 2, and 7. To merge these:

The ranked results from VectorIndex and BM25Index combined into one table of each text chunk's rank from both indexes.

First, create a table showing each text chunk and its rank from both search methods:

  • Section 2: Rank 1 from vector, rank 2 from BM25
  • Section 7: Rank 2 from vector, rank 3 from BM25
  • Section 6: Rank 3 from vector, rank 1 from BM25

Table of each section's ranks from vector and BM25 with its RRF score, noting a higher score means a more relevant chunk.

Then apply the RRF formula to calculate a combined score for each chunk:

RRF_score(d) = Σ(1 / (k + rank_i(d)))

Where k is a constant (typically 60, but we'll use 1 for clearer results) and rank_i(d) is the rank of document d in the i-th search result.

Reciprocal Rank Fusion formula and a table of three sections' vector and BM25 ranks and score, where higher is more relevant.

For our example:

  • Section 2: 1.0/(1+1) + 1.0/(1+2) = 0.833
  • Section 7: 1.0/(1+2) + 1.0/(1+3) = 0.583
  • Section 6: 1.0/(1+3) + 1.0/(1+1) = 0.75

Table of each text chunk's rank from vector, rank from BM25, score and final rank, where a higher score is more relevant.

The final ranking becomes: Section 2 (0.833), Section 6 (0.75), Section 7 (0.583). This makes intuitive sense - Section 2 performed well in both searches, Section 6 had mixed results, and Section 7 ranked lower overall.

The RRF table described above, adding a "Final Rank" column and the note that higher score means more relevant text chunk.

Implementation

The Retriever class implementation is straightforward:

Retriever class in a notebook that raises errors for no indexes, non-string query text, non-positive k and negative k_rrf.

python
class Retriever:
    def __init__(self, *indexes):
        self._indexes = list(indexes)
    
    def add_document(self, document):
        for index in self._indexes:
            index.add_document(document)
    
    def search(self, query_text, k=1, k_rrf=60):
        # Get results from all indexes
        all_results = [index.search(query_text, k) for index in self._indexes]
        
        # Apply reciprocal rank fusion
        # ... merge logic here ...

The merge logic left out of the code above: it builds doc_ranks, defines calc_rrf_score, then keeps docs scoring above 0.

The merge logic tracks document ranks across all search results, calculates RRF scores, and returns the top-k documents sorted by their combined scores.

Testing the Hybrid Approach

When testing with the query "what happened with INC-2023-Q4-011?", the hybrid approach delivers much better results than vector search alone:

Vector search alone, returning Section 10: Cybersecurity Analysis at distance 0.634, Section 3: Financial Analysis at 0.809.

The results now correctly prioritize:

  1. Section 10: Cybersecurity Analysis (the actual incident report)
  2. Section 2: Software Engineering (relevant context)
  3. Section 5: Legal Developments (less relevant but still related)

Notebook output: Section 10 Cybersecurity Analysis scores about 0.0325, Section 2 about 0.0320, Section 5 about 0.0308.

Benefits of the Hybrid Architecture

This design offers several advantages:

  • Modular design: Each search index is implemented independently with the same API
  • Easy extensibility: You can add new search methods by implementing the same search() and add_document() interface
  • Better accuracy: Combines semantic understanding with exact keyword matching
  • Flexible fusion: The RRF algorithm works regardless of how many search indexes you combine

Retriever sends the question to VectorIndex, BM25Index and a third box labeled ???Index, then merges the two result sets.

The consistent API means you could easily add a third search index - perhaps one that specializes in named entity recognition or handles specific document types - and the Retriever would automatically incorporate its results into the final ranking.

Diagram of the Retriever: a user question goes to both the VectorIndex and the BM25Index, whose results are merged.

This hybrid search foundation provides significantly more robust retrieval than either method alone, setting up your RAG pipeline for better performance across a wider range of query types.