Loading

A typical eval workflow

Lesson 118 min
Loading

A typical prompt evaluation workflow follows five key steps that help you systematically improve your prompts through objective measurement. While there are many different ways to assemble these workflows and various open source and paid tools available, understanding the core process helps you start small and scale up as needed.

The five steps of the prompt eval workflow, from drafting a prompt to changing the prompt and repeating, described below.

Step 1: Draft a Prompt

Start by writing an initial prompt that you want to improve. For this example, we'll use a simple prompt:

python
prompt = f"""
Please answer the user's question:

{question}
"""

The initial prompt draft shown above, with a note that we will not know if it is effective until we evaluate it objectively.

This basic prompt will serve as our baseline for testing and improvement.

Step 2: Create an Evaluation Dataset

Your evaluation dataset contains sample inputs that you'll feed into your prompt. Since our prompt only has one input (the user's question), we need a collection of different questions to test with.

The eval workflow at the Create an Eval Dataset step: a "Question" column holding the three questions listed below.

The dataset contains questions that we will merge with our prompt. You can assemble these datasets by hand or generate them using Claude. In real-world evaluations, you might have tens, hundreds, or even thousands of different records, but we'll start with just three questions for this example:

  • What's 2+2?
  • How do I make oatmeal?
  • How far away is the Moon?

Step 3: Feed Through Claude

Take each question from your dataset and merge it with your prompt template to create complete prompts. Then send each one to Claude and collect the responses.

A prompt with a question placeholder, three test questions such as "What's 2+2?", and Claude's replies such as "2 + 2 = 4".

For example, the first question becomes a complete prompt that Claude processes and returns an answer like "2 + 2 = 4". You repeat this process for all questions in your dataset, building a collection of question-answer pairs.

Step 4: Feed Through a Grader

Now comes the crucial step of objectively measuring the quality of Claude's responses. You take each question-answer pair and feed them into a grader that scores the responses.

Grader stage of the eval pipeline highlighted: the three question and answer pairs go into a grader, scored 10, 4 and 9.

The grader assigns scores (typically 1-10) based on answer quality:

  • 10 = Perfect answer with no room for improvement
  • 4 = Adequate but definitely room for improvement
  • Lower scores indicate poor responses

After scoring all responses, you average the scores together. In our example, scores of 10, 4, and 9 average to 7.66, giving you an objective measurement of your prompt's performance.

All four eval stages, with the grader scoring answers such as "Add hot water to dry oatmeal." and averaging the scores.

Step 5: Change Prompt and Repeat

With your baseline score established, you can now modify your prompt and run the entire process again to see if your changes improve performance.

The five-step eval workflow with the last step, "Change Prompt and Repeat", highlighted and the revised prompt shown below.

For example, you might enhance the original prompt by adding more specific instructions:

python
prompt = f"""
Please answer the user's question:

{question}

Answer the question with ample detail
"""

Prompt Scoring

The power of this workflow lies in getting objective measurements of prompt performance. You can compare scores between different prompt versions to determine which performs better.

Prompt v1 scored 7.66, and prompt v2, which adds "Answer the question with ample detail", scored 8.7.

In our example:

  • Prompt v1 scored 7.66
  • Prompt v2 scored 8.7

The higher score for v2 provides objective evidence that adding "Answer the question with ample detail" improved the prompt's performance. You can then use the better-performing version or continue iterating to achieve even higher scores.

This systematic approach removes guesswork from prompt improvement and gives you a reliable framework for optimization. While there's complexity in implementing effective graders, this workflow provides a solid foundation for building your own evaluation system.