Loading
Loading

Resources in MCP allow your server to expose data that can be directly included in prompts, rather than requiring tool calls to access information. This creates a more efficient way to provide context to AI models like Claude.

Understanding the Resource Flow

To fill the autocomplete, the MCP client reads docs://documents from the MCP server and returns doc names to our code.

When a user wants to access resource content, the flow works like this:

  • User requests information about a resource (like "@report.pdf")
  • Your code needs a list of document names for autocomplete
  • MCP Client sends a ReadResourceRequest to the MCP Server
  • Server responds with a ReadResourceResult containing the resource data
  • Your code can then put this data directly into prompts

Implementing Resource Reading

To read resources from your MCP client, you'll need to implement a read_resource function. First, add the necessary imports:

python
import json
from pydantic import AnyUrl

The core function makes a request to your MCP session and processes the response:

python
async def read_resource(self, uri: str) -> Any:
    result = await self.session().read_resource(AnyUrl(uri))
    resource = result.contents[0]

Handling Different Resource Types

Resources can return different types of content, so you need to check the MIME type and parse accordingly:

python
if isinstance(resource, types.TextResourceContents):
    if resource.mimeType == "application/json":
        return json.loads(resource.text)
    
    return resource.text

This approach handles two main scenarios:

  • JSON resources that need parsing
  • Plain text resources that can be returned as-is

Testing Resource Access

MCP Inspector Resources tab: reading docs://documents/report.pdf returns mimeType "text/plain" and the report text.

You can verify your resource implementation works by testing it in your application. When you type "@" followed by a resource name, you should see an autocomplete list of available resources. Selecting one will include its contents directly in your prompt.

The key advantage of this approach is efficiency - Claude receives the document content immediately without needing to make additional tool calls to access the information.

Resource vs Tool Usage

Resources are particularly useful when:

  • You have static or semi-static content that's frequently referenced
  • You want to reduce the number of API calls
  • The content should be immediately available in the prompt context

This differs from tools, which are better for dynamic operations or when you need the AI to decide whether to access certain information based on the conversation context.