Loading
Loading

Agents represent a shift from the structured workflows we've explored earlier. While workflows excel when you know the exact steps needed to complete a task, agents shine when the path forward isn't clear. Instead of defining a rigid sequence, you give Claude a goal and a set of tools, then let it figure out how to combine those tools to achieve the objective.

A "Goal" and a set of "Tools" feed into Claude, which produces a plan to use those tools to achieve the goal.

This flexibility makes agents attractive for developers. You can build an agent once, ensure it works reasonably well, and then deploy it to handle a wide variety of tasks. However, this approach comes with significant drawbacks around reliability and cost that we'll explore later.

How Tools Make the Agent

The real power of agents lies in their ability to combine simple tools in unexpected ways. Consider a basic set of datetime tools we covered earlier in the course:

Table of the three datetime tools listed below, with the point that we rely upon Claude's abilities to combine tools.

  • get_current_datetime - Returns the current date and time
  • add_duration_to_datetime - Adds time to a given date
  • set_reminder - Creates a reminder for a specific time

Each tool is simple on its own, but Claude can combine them to handle diverse requests:

Six tasks mapped to their tool call chains, such as a March 21, 2030 reminder at 8AM that calls only set_reminder.

For "What's the time?", Claude simply calls get_current_datetime. For "What day of the week is it in 11 days?", it chains get_current_datetime followed by add_duration_to_datetime. More complex requests like "Set a reminder to go to the gym next Wednesday" require all three tools in sequence.

Claude can even recognize when it needs additional information. When asked "When does my 90-day warranty expire?", it first asks the user when they obtained the warranty, then uses that information with add_duration_to_datetime to calculate the expiration date.

Tools Should Be Abstract

The key insight for building effective agents is providing reasonably abstract tools rather than hyper-specialized ones. Claude Code demonstrates this principle perfectly.

Claude Code's generic tools, including LS to list files, versus specialized tools it lacks such as "Create Migration".

Claude Code has access to generic, flexible tools:

  • bash - Run commands
  • glob - Find files
  • grep - Search file contents
  • read - Read a file
  • write - Create a file
  • edit - Edit a file
  • webfetch - Fetch a URL

Notice what Claude Code doesn't have - specialized tools like "Refactor" or "Run Tests" or "Install Dependencies". Instead, it figures out how to accomplish these tasks by combining the basic tools available. To install dependencies, it reads project files to understand the configuration, then uses bash to run the appropriate installation commands.

Best Practice: Provide Reasonably Abstract Tools

When building agents, focus on tools that Claude can combine creatively rather than tools that solve one specific problem. Consider a social media video creation agent:

Four tools for a social media video agent, listed below; bash gives access to FFMPEG to stitch images and sound into video.

Effective tools for this agent might include:

  • bash - Provides access to FFMPEG for video processing
  • generate_image - Creates images from text prompts
  • text_to_speech - Converts text to audio
  • post_media - Publishes content to social media

This tool set enables both simple and complex interactions. A user might request "Create and post a video on Python programming," and the agent handles everything automatically. Alternatively, the interaction could be more collaborative:

Two Marketing Agent chats: replies are "OK, I will create and post the video" and "Sure! Does this one work?" with an image.

The user might say "I want you to make a video on Python, but first I want to pick out an initial image for the video." The agent can generate a sample image, show it to the user for approval, then proceed with video creation once confirmed.

This flexibility emerges naturally from providing the right level of abstraction in your tools. Each tool should be general enough to be useful in multiple contexts, but specific enough to accomplish meaningful work when combined with others.