Loading
Loading

When building applications with Claude, you'll often encounter tasks that can't be completed in a single request. This is where workflows and agents come in - they're strategies for handling complex, multi-step processes.

You've actually been using these concepts throughout this course. Remember when we used tools and let Claude figure out how to complete tasks? That was an agent in action.

Choosing Between Workflows and Agents

Side-by-side definitions of workflows and agents and when to use each, described below.

The decision comes down to how well you understand the task:

  • Use workflows when you can picture the exact flow or steps that Claude should go through to solve a problem, or when your app's UX constrains users to a set of tasks
  • Use agents when you're not sure exactly what task or task parameters you'll give to Claude

Workflows are series of calls to Claude meant to solve a specific problem through a predetermined series of steps. Agents give Claude a goal and a set of tools, expecting Claude to figure out how to complete the goal through the provided tools.

A Real-World Workflow Example

Mock "Image to CAD" web page with a drag and drop box and a photo of a metal bracket turned into a 3D model.

Let's look at a practical example: building an "Image to CAD" application. Users drag and drop an image of a metal part, and the app creates a STEP file (an industry standard for 3D models).

Four Image to CAD workflow steps, feed image to Claude, model with CadQuery, render, then grade and loop back to fix issues.

Here's how we might break this down into workflow steps:

  1. Feed the image into Claude, asking it to describe the object in detail
  2. Based on the description, ask Claude to use the CadQuery library to model the object
  3. Create a rendering of the 3D model
  4. Ask Claude to grade the rendering against the original image. If there are issues, fix them and repeat

This is a perfect workflow scenario because we have a pretty good idea of exactly what to do when a user supplies an image file, and we can easily write all of this out with code as a predefined series of steps.

The Evaluator-Optimizer Pattern

Evaluator-optimizer workflow in which a Producer and a Grader trade submissions and feedback until output is accepted.

The CAD example demonstrates a common workflow pattern called the evaluator-optimizer:

  • Producer: Takes input and creates output (Claude using CadQuery to model and render)
  • Grader: Evaluates the output against criteria
  • Feedback loop: If the grader rejects the output, feedback goes back to the producer for improvement
  • Acceptance: The cycle continues until the grader accepts the output

Why Learn Workflow Patterns?

Identifying different workflows gives you a set of repeatable recipes for implementing your own features. The evaluator-optimizer is one workflow pattern that has worked well for other engineers - consider using it in your own applications!

Remember, workflows don't implement themselves. You still need to write the actual code. But having these proven patterns as starting points can save you significant time and help you avoid common pitfalls that others have already solved.