Loading

Being clear and direct

Lesson 172 min
Loading

The first line of your prompt is the most important part of your entire request. This is where you set the stage for everything that follows, and getting it right can dramatically improve your results.

Being Clear and Direct

When crafting that crucial first line, you want to focus on two key principles: clarity and directness. This means using simple language that leaves no room for ambiguity about what you want Claude to do.

Side-by-side rules for clear prompts and direct prompts, each with a weak prompt and a better one, described below.

Clear Communication

Being "clear" means:

  • Use simple language that anyone can understand
  • State exactly what you want without beating around the bush
  • Lead with a straightforward statement of Claude's task

Instead of writing something vague like "I need to know about those things people put on their roofs that use sun - those solar panel things, I think they're called," be direct and write: "Write three paragraphs about how solar panels work."

Direct Instructions

Being "direct" focuses on how you structure your request:

  • Use instructions, not questions
  • Start with direct action verbs like "Write," "Create," or "Generate"

Rather than asking "I was reading about renewable energy and geothermal energy sounds neat. What countries use it?" try: "Identify three countries that use geothermal energy. Include generation stats for each."

Putting It Into Practice

Let's see this technique in action. Starting with a weak prompt that simply asked "What should this person eat?" we can apply our clear and direct approach.

The improved version becomes: Generate a one-day meal plan for an athlete that meets their dietary restrictions.

This revision immediately tells Claude:

  • What action to take (generate)
  • What to create (a meal plan)
  • Key constraints (one day, for an athlete, meeting dietary restrictions)

Results Matter

This simple change can make a significant difference in output quality. In our example, the evaluation score jumped from 2.32 to 3.92 - a substantial improvement from just restructuring that opening line.

The key takeaway: start strong with a clear, direct statement that uses an action verb and explicitly defines the task. This sets Claude up for success and gives you much better results right from the start.