Loading
Loading

When working with Claude, one of the most effective ways to improve your results is to be specific about what you want. Instead of leaving everything up to the model's interpretation, you can provide clear guidelines or steps that direct Claude toward the kind of output you're looking for.

Think about it this way: if you ask Claude to "write a short story about a character who discovers a hidden talent," Claude could go in countless directions. The story might be 200 words or 2,000 words. It might have one character or five. It might focus on comedy or drama. Without guidance, you're rolling the dice on what you'll get.

The same short story prompt labeled "Not Great" beside a "Better!" version that adds three numbered guidelines.

Two Types of Guidelines

There are two main approaches to being specific in your prompts, and you'll often see them used together in professional applications.

Quality Guidelines

The first type focuses on listing qualities that your output should have. These guidelines control attributes like:

  • Length constraints (keep under 1,000 words)
  • Structural requirements (include a clear action that reveals the character's talent)
  • Content specifications (include at least one supporting character)

Process Steps

The second type provides specific steps for the model to follow. This approach makes Claude think through different options and considerations before generating the final response. For example:

  1. Brainstorm 3 talents that would create dramatic tension
  2. Pick the most interesting talent
  3. Outline a pivotal scene that reveals the talent
  4. Brainstorm 3 supporting character types that could increase the impact of this discovery

The same short story prompt twice, once with a list of qualities the output should have and once with four steps to follow.

Real-World Results

The impact of being specific can be dramatic. In testing a meal planning prompt, adding guidelines improved the evaluation score from 3.92 to 7.86 - more than doubling the quality of the output. Here's what that looked like in practice:

Generate a one-day meal plan for an athlete that meets their dietary restrictions.

- Height: {prompt_inputs["height"]}
- Weight: {prompt_inputs["weight"]}
- Goal: {prompt_inputs["goal"]}
- Dietary restrictions: {prompt_inputs["restrictions"]}

Guidelines:
1. Include accurate daily calorie amount
2. Show protein, fat, and carb amounts
3. Specify when to eat each meal
4. Use only foods that fit restrictions
5. List all portion sizes in grams
6. Keep budget-friendly if mentioned

When to Use Each Approach

Quality guidelines work well for almost any prompt you write. They're your baseline for ensuring consistent, useful output.

Process steps are particularly valuable when you're dealing with:

  • Troubleshooting complex problems
  • Decision making scenarios
  • Critical thinking tasks
  • Situations where you want Claude to consider multiple perspectives

For example, if you're asking Claude to analyze why a sales team's performance dropped 30% last quarter, you might want to force it to consider market conditions, individual performance, organizational changes, and customer feedback - areas it might not naturally explore without specific direction.

An example prompt asking for a one page decision report on a sales team's 30% drop, with five numbered steps to follow.

The key is recognizing that Claude, like any tool, works better when you give it clear instructions about both what you want and how to get there. Being specific isn't about micromanaging the AI - it's about setting up the conditions for success.