Loading
Loading

When building a RAG pipeline, you'll quickly discover that semantic search alone doesn't always return the best results. Sometimes you need exact term matches that semantic search might miss. The solution is to combine semantic search with lexical search using a technique called BM25.

The Problem with Semantic Search Alone

Let's say you're searching for a specific incident ID like "INC-2023-Q4-011" in a document. While this exact term appears multiple times in relevant sections, semantic search might return unrelated sections that are semantically similar but don't actually contain the specific term you're looking for.

We want the Cybersecurity and Software Engineering sections, but got Cybersecurity and Financial Analysis for this query.

This happens because semantic search focuses on meaning rather than exact matches. When you need precise term matching, you need a different approach.

Hybrid Search Strategy

The solution is to run two searches in parallel and merge the results:

The user question about INC-2023-Q4-011 runs through semantic and lexical search in parallel, then their results merge.

  • Semantic Search - Uses embeddings and vector databases for meaning-based matching
  • Lexical Search - Uses classic text search for exact term matching
  • Merge Results - Combines both result sets for better coverage

How BM25 Works

BM25 (Best Match 25) is a popular algorithm for lexical search in RAG pipelines. Here's how it processes a search query:

BM25 on "a INC-2023-Q4-011": "a" has frequency 5 and low importance, "INC-2023-Q4-011" has frequency 1 and high importance.

The algorithm follows these key steps:

  1. Tokenize the query - Break the user's question into individual terms
  2. Count term frequency - See how often each term appears across all documents
  3. Weight terms by rarity - Terms used less frequently get higher importance scores
  4. Find best matches - Return chunks that contain more instances of the higher-weighted terms

The key insight is that rare terms like "INC-2023-Q4-011" are much more important for search than common words like "a" or "the".

Here's how to set up a BM25 search system:

python
# Create a BM25 store
store = BM25Index()

# Add documents to the store
for chunk in chunks:
    store.add_document({"content": chunk})

# Search the store
results = store.search("What happened with INC-2023-Q4-011?", 3)

The BM25 implementation provides the same API as your semantic search system - both have add_document() and search() methods, making them easy to use together.

Better Search Results

When you run the same query through BM25 that failed with semantic search alone, you get much better results. Instead of returning irrelevant sections, BM25 prioritizes the sections that actually contain your specific search terms.

The algorithm correctly identifies that "INC-2023-Q4-011" is a rare, important term and ranks documents containing it much higher than documents with only common words from the query.

Next Steps

Now that you have both semantic and lexical search systems working independently, the next step is merging their results. This hybrid approach gives you the best of both worlds - the contextual understanding of semantic search combined with the precision of exact term matching from lexical search.

The user question about INC-2023-Q4-011 runs through semantic and lexical search in parallel, then their results merge.

Both search systems use similar APIs, making it straightforward to query both in parallel and combine their results into a single, more comprehensive result set.