When Claude answers questions based on documents you provide, users might assume it's just pulling information from its training data. But what if Claude is actually citing specific sources? The citations feature lets you show users exactly where Claude found its information, building trust and transparency into your AI applications.
Why Citations Matter
Without citations, users see Claude's responses as coming from memory. They have no way to verify the information or understand that it's based on specific documents you provided. Citations solve this by showing users the exact source material Claude used to generate each part of its response.
Enabling Citations
To enable citations, add two fields to your document message:
{
"type": "document",
"source": {
"type": "base64",
"media_type": "application/pdf",
"data": file_bytes,
},
"title": "earth.pdf",
"citations": { "enabled": True }
}The title field gives your document a name that appears in citations. The citations field with enabled: True tells Claude to track where it finds information.
Citation Structure
When citations are enabled, Claude's response becomes more complex. Instead of simple text, you get structured content with citation information:
Each citation contains:
- cited_text - The exact text Claude is referencing from your document
- document_index - Which document (if you provided multiple)
- document_title - The title you assigned to the document
- start_page_number - Where the cited text begins
- end_page_number - Where the cited text ends
Building Citation Interfaces
The real power of citations comes from building user interfaces that display them. You can create numbered references in the text that link to detailed citation information:
When users hover over or click citation numbers, they see exactly which document and pages Claude referenced. This transparency helps users verify information and builds confidence in Claude's responses.
Citations with Plain Text
Citations aren't limited to PDFs. You can also use them with plain text documents:
{
"type": "document",
"source": {
"type": "text",
"media_type": "text/plain",
"data": article_text,
},
"title": "earth article",
"citations": { "enabled": True }
}With plain text, you get CitationCharLocation objects instead of page locations. These provide character positions within the text, allowing you to highlight the exact sentences or paragraphs Claude referenced.
When to Use Citations
Citations are essential when:
- Users need to verify information accuracy
- You're working with sensitive or important documents
- Transparency about sources builds trust in your application
- Users might want to read the original source material
By implementing citations, you transform Claude from a "black box" that gives answers into a transparent system that shows its work, making your AI applications more trustworthy and verifiable.