Loading
Loading

When evaluating AI models that generate code, you need more than just checking if the response makes sense. You also need to verify that the generated code actually has valid syntax and follows the correct format. This is where code-based grading comes in.

How Code Grading Works

Code grading validates two key aspects of AI-generated responses:

Format and Valid Syntax grouped under the code grader and Task Following under the model grader, described below.

  • Format - The response should return only the requested code type (Python, JSON, or Regex) without explanations
  • Valid Syntax - The generated code should actually parse correctly as the intended language
  • Task Following - The response should directly address what was asked and be accurate

The first two criteria are handled by the code grader, while task following is evaluated by the model grader. Together, they provide a comprehensive evaluation.

Syntax Validation Functions

To check if generated code has valid syntax, you can create three helper functions that attempt to parse the output:

The three validators below parse output as JSON, parse it to a Python abstract syntax tree, or compile it as a regex.

python
import ast
import json
import re

def validate_json(text):
    try:
        json.loads(text.strip())
        return 10
    except json.JSONDecodeError:
        return 0

def validate_python(text):
    try:
        ast.parse(text.strip())
        return 10
    except SyntaxError:
        return 0

def validate_regex(text):
    try:
        re.compile(text.strip())
        return 10
    except re.error:
        return 0

Each function tries to parse the text as its respective format. If parsing succeeds, it returns a perfect score of 10. If it fails with an error, the syntax is invalid and returns 0.

Dataset Format Requirements

For the code grader to know which validator to use, your test cases need to specify the expected output format:

json
{
    "task": "Create a Python function to validate an AWS IAM username",
    "format": "python"
}

You can update your dataset generation prompt to automatically include this format field by adding it to the example output structure.

Improving Prompt Clarity

To get better results from your AI model, make your prompt instructions more specific about the expected output format:

* Respond only with Python, JSON, or a plain Regex
* Do not add any comments or commentary or explanation

You can also use a pre-filled assistant message with code blocks to encourage the model to return just the raw code:

python
add_assistant_message(messages, "```code")
output = chat(messages, stop_sequences=["```"])

This tells Claude to start generating code content without having to specify whether it's Python, JSON, or Regex upfront.

Combining Scores

First, pick the validator that matches each test case:

python
def grade_syntax(output, test_case):
    if test_case["format"] == "json":
        return validate_json(output)
    if test_case["format"] == "python":
        return validate_python(output)
    return validate_regex(output)

The final step is merging the model grader score with the code grader score. A simple approach is to average them inside run_test_case:

python
model_grade = grade_by_model(test_case, output)
model_score = model_grade["score"]
syntax_score = grade_syntax(output, test_case)

score = (model_score + syntax_score) / 2

This gives equal weight to both content quality and technical correctness. You might adjust these weights based on what matters more for your specific use case.

Testing Your Implementation

Once you've implemented code grading, run your evaluation to get a baseline score. The score itself isn't inherently good or bad - what matters is whether you can improve it by refining your prompts. This gives you a quantitative way to measure prompt engineering progress rather than relying on subjective assessment.