Loading
Loading

The notebooks for this course aren't available here.

Contextual retrieval is a technique that improves RAG pipeline accuracy by solving a fundamental problem: when you split a document into chunks, each chunk loses its connection to the broader document context.

The Problem with Standard Chunking

When you take a source document and break it into chunks for your vector database, each individual piece no longer knows where it came from or how it relates to the rest of the document. This can hurt retrieval accuracy because the chunks lack important contextual information.

Text chunks, two citing incident INC-2023-Q4-011, and the source document feed a prompt asking Claude to situate the chunk.

How Contextual Retrieval Works

Contextual retrieval adds a preprocessing step before inserting chunks into your retriever database. Here's the process:

  • Take each individual chunk and the original source document
  • Send both to Claude with a specific prompt asking it to add context
  • Claude generates a short snippet that "situates" the chunk within the larger document
  • Combine this context with the original chunk to create a "contextualized chunk"
  • Use the contextualized chunk in your vector and BM25 indexes

Claude's context snippet plus an input chunk headed "Section 1: Software Engineering" merge into one contextualized chunk.

For example, if you have a section about software engineering that mentions a 2023 incident, Claude might generate context like: "This section is from a larger report about a cross-discipline group. It includes mention of INC-2023-04-011, which is also mentioned in the Cybersecurity Analysis section."

Claude's context snippet plus an input chunk headed "Section 1: Software Engineering" merge into one contextualized chunk.

Handling Large Documents

A common problem is when your source document is too large to fit into Claude's context window. You can still use contextual retrieval by providing a reduced set of context:

Nine chunks of a document, with only chunks 1 to 3 and 7 and 8 given as context for the target chunk 9, described below.

Instead of including the entire document, provide:

  • A few chunks from the start of the document (often containing summaries or abstracts)
  • Chunks immediately before the chunk you're contextualizing

This approach gives Claude enough information to understand the document structure and immediate context without overwhelming the prompt.

Implementation Example

Here's a basic function for adding context to chunks:

python
def add_context(text_chunk, source_text):
    prompt = f"""
Write a short and succinct snippet of text to situate this chunk within the
overall source document for the purposes of improving search retrieval of the chunk.

Here is the original source document:
<document>
{source_text}
</document>

Here is the chunk we want to situate within the whole document:
<chunk>
{text_chunk}
</chunk>

Answer only with the succinct context and nothing else.
"""
    
    messages = []
    add_user_message(messages, prompt)
    result = chat(messages)
    
    return text_from_message(result) + "\n" + text_chunk

For large documents, you can implement a strategy that selects relevant context chunks:

python
# Add context to each chunk, then add to the retriever
num_start_chunks = 2
num_prev_chunks = 2

for i, chunk in enumerate(chunks):
    context_parts = []
    
    # Initial set of chunks from the start of the doc
    context_parts.extend(chunks[: min(num_start_chunks, len(chunks))])
    
    # Additional chunks ahead of the current chunk we're contextualizing
    start_idx = max(0, i - num_prev_chunks)
    context_parts.extend(chunks[start_idx:i])
    
    context = "\n".join(context_parts)
    
    contextualized_chunk = add_context(chunk, context)
    retriever.add_document({"content": contextualized_chunk})

When to Use Contextual Retrieval

This technique is most valuable when:

  • Your documents have complex internal relationships between sections
  • Chunks reference concepts defined elsewhere in the document
  • Understanding the document structure is important for accurate retrieval
  • You're working with technical documents, reports, or academic papers

While contextual retrieval adds processing time and cost (since you're making additional API calls), it can significantly improve retrieval accuracy for complex documents where context matters.