Loading

Controlling model output

Lesson 87 min
Loading

Beyond crafting better prompts, there are two powerful techniques for controlling Claude's output: prefilled assistant messages and stop sequences. These methods give you precise control over how Claude responds and when it stops generating text.

Prefilled Assistant Messages

Message prefilling lets you provide the beginning of Claude's response, which it will then continue from that starting point. This technique is incredibly useful for steering Claude in a specific direction.

User message "Is tea or coffee better at breakfast?" goes to Claude, which returns an assistant message of "???".

Here's how it works: instead of just sending a user message, you add an assistant message at the end of your message list. Claude sees this assistant message and thinks "I've already started responding to this question, so I should continue from where I left off."

Claude continues the prefilled text with "it has higher caffeine content which helps with alertness in the morning".

For example, if you ask "Is tea or coffee better at breakfast?" without prefilling, Claude typically gives a balanced response mentioning both options. But if you add an assistant message saying "Coffee is better because", Claude will continue from there and build a case for coffee.

The key thing to understand is that Claude continues from exactly where your prefilled text ends. If you write "Coffee is better because", Claude won't repeat that text - it will pick up right after "because" and complete the thought.

Here's the code structure:

python
messages = []
add_user_message(messages, "Is tea or coffee better at breakfast?")
add_assistant_message(messages, "Coffee is better because")
answer = chat(messages)

You can steer Claude in any direction using this technique:

  • Favor coffee: "Coffee is better because"
  • Favor tea: "Tea is better because"
  • Take a contrarian stance: "Neither is very good because"

Stop Sequences

Stop sequences force Claude to end its response as soon as it generates a specific string of characters. This is perfect for controlling the length or endpoint of responses.

Diagram of the user message "Count from 1 to 10" sent to Claude with stop sequences set to "5", and the reply "1, 2, 3, 4,".

The concept is straightforward: you provide a list of strings, and when Claude generates any of those strings, it immediately stops and returns whatever it has generated up to that point.

To use stop sequences, let your chat function take a list of them:

python
def chat(messages, system=None, temperature=1.0, stop_sequences=[]):
    params = {
        "model": model,
        "max_tokens": 1000,
        "messages": messages,
        "temperature": temperature
    }
    if system:
        params["system"] = system
    if stop_sequences:
        params["stop_sequences"] = stop_sequences

    message = client.messages.create(**params)
    return message.content[0].text

For example, ask Claude to "Count from 1 to 10" with a stop sequence of "5":

python
add_user_message(messages, "Count from 1 to 10")
answer = chat(messages, stop_sequences=["5"])

This returns: "1, 2, 3, 4, " - stopping right before the "5" is included in the output.

You can be more precise with your stop sequences. If you want to avoid the trailing comma and space, use stop_sequences=[", 5"] instead. This will give you a cleaner result: "1, 2, 3, 4".

Stop sequences are particularly useful for:

  • Limiting list lengths
  • Stopping at specific markers or delimiters
  • Creating consistent output formats
  • Preventing overly long responses

Both techniques give you fine-grained control over Claude's behavior, allowing you to create more predictable and targeted responses for your applications.