Loading

Prompts in MCP servers let you define pre-built, high-quality instructions that clients can use instead of writing their own prompts from scratch. Think of them as carefully crafted templates that give better results than what users might come up with on their own.

Why Use Prompts?

Let's say you want Claude to reformat a document into markdown. A user could just type "convert report.pdf to markdown" and get decent results. But they'd probably get much better output if they used a thoroughly tested, specialized prompt that you've designed specifically for document formatting.

The key insight is that while users can accomplish these tasks on their own, they'll get superior results when using prompts that have been carefully engineered and tested by the MCP server authors.

How Prompts Work

Prompts define a set of user and assistant messages that clients can use directly. When a client requests a prompt, your server returns a list of messages that can be sent straight to Claude.

The basic structure looks like this:

python
@mcp.prompt(
    name="format",
    description="Rewrites the contents of a document in Markdown format",
)
def format_document(
    doc_id: str = Field(description="Id of the document to format"),
) -> list[base.Message]:
    # Return a list of messages

Building a Format Command

Here's a practical example. We'll create a format command that lets users type /format doc_id to reformat any document into markdown syntax.

The prompt implementation includes detailed instructions for Claude:

python
def format_document(
    doc_id: str = Field(description="Id of the document to format"),
) -> list[base.Message]:
    prompt = f"""
Your goal is to reformat a document to be written with markdown syntax.

The id of the document you need to reformat is:

{doc_id}


Add in headers, bullet points, tables, etc as necessary. Feel free to add in structure.
Use the 'edit_document' tool to edit the document. After the document has been reformatted...
"""
    
    return [
        base.UserMessage(prompt)
    ]

Testing Your Prompts

You can test prompts using the MCP Inspector. Navigate to the Prompts tab, select your prompt, and provide any required parameters.

The inspector shows you exactly what messages will be sent to Claude, including how any parameters get interpolated into the prompt text.

Key Benefits

  • Quality control - You can test and refine prompts before users see them
  • Consistency - Users get reliable results every time
  • Specialization - Prompts can be tailored to your server's specific domain
  • Reusability - Multiple clients can use the same well-crafted prompts

Implementation Details

Don't forget to import the base module for message types:

python
from mcp.server.fastmcp import FastMCP
from mcp.server.fastmcp.prompts import base

Prompts should be high quality, well-tested, and relevant to your MCP server's overall purpose. In our document management example, formatting prompts make perfect sense since the server specializes in document operations.