Loading

Defining tools with MCP

Lesson 5210 min
Loading

Building an MCP server becomes much simpler when you use the official Python SDK. Instead of writing complex JSON schemas by hand, you can define tools with decorators and let the SDK handle the heavy lifting.

Our MCP server's read and update tools connected to four files: document.pdf, spreadsheet.xlsx, report.txt and spec.md.

In this example, we're creating a document management server with two core tools: one to read documents and another to update them. All documents exist in memory as a simple dictionary where keys are document IDs and values are the content.

Setting Up the MCP Server

The project uses version 1 of the MCP Python SDK, and its setup installs that version for you. If you set up your own project, install "mcp[cli]<2". Version 2 renamed FastMCP to MCPServer, so the import below fails on it.

The Python MCP SDK makes server creation straightforward. You can initialize a server with just one line:

python
from mcp.server.fastmcp import FastMCP
from pydantic import Field

mcp = FastMCP("DocumentMCP", log_level="ERROR")

This creates a fully functional MCP server that can handle tool definitions, client connections, and message routing.

Tool Definition with Decorators

Our MCP server's read and update tools connected to four files: document.pdf, spreadsheet.xlsx, report.txt and spec.md.

The SDK's decorator approach eliminates the need for manual JSON schema writing. Here's how you define a simple tool:

python
@mcp.tool(
    name="add_ints",
    description="Add two integers together",
)
def tool_fn(
    a=Field(description="First number to add"),
    b=Field(description="Second number to add"),
) -> int:
    return a + b

Behind the scenes, MCP generates the complete tool schema that Claude needs to understand when and how to use your tool.

Building the Document Reader Tool

The first tool reads document contents by ID. It takes a document identifier and returns the corresponding content from our in-memory dictionary:

python
@mcp.tool(
    name="read_doc_contents",
    description="Read the contents of a document and return it as a string."
)
def read_document(
    doc_id: str = Field(description="Id of the document to read")
):
    if doc_id not in docs:
        raise ValueError(f"Doc with id {doc_id} not found")
    
    return docs[doc_id]

The function includes basic error handling to catch requests for non-existent documents. When Claude calls this tool with a valid document ID, it receives the full document content as a string.

Creating the Document Editor Tool

The second tool performs simple find-and-replace operations on documents. It requires three parameters: the document ID, the text to find, and the replacement text:

python
@mcp.tool(
    name="edit_document",
    description="Edit a document by replacing a string in the documents content with a new string."
)
def edit_document(
    doc_id: str = Field(description="Id of the document that will be edited"),
    old_str: str = Field(description="The text to replace. Must match exactly, including white space."),
    new_str: str = Field(description="The new text to insert in place of the old text.")
):
    if doc_id not in docs:
        raise ValueError(f"Doc with id {doc_id} not found")
    
    docs[doc_id] = docs[doc_id].replace(old_str, new_str)

This implementation uses Python's built-in string replace method, which requires exact matches including whitespace. The tool modifies the document in place within our dictionary.

Key Benefits of the SDK Approach

  • No manual JSON schema writing required
  • Type hints provide automatic parameter validation
  • Field descriptions help Claude understand tool usage
  • Error handling integrates naturally with Python exceptions
  • Tool registration happens automatically through decorators

The MCP Python SDK transforms tool creation from a complex schema-writing exercise into straightforward Python function definitions. Your tools become more maintainable and easier to test, while Claude gets all the metadata it needs to use them effectively.