Loading

Environment inspection

Lesson 652 min
Loading

Claude operates blindly - it needs to be able to observe the environment around it to understand the results of its actions. This concept, called environment inspection, is crucial for building effective AI agents.

Why Environment Inspection Matters

Think about Claude's perspective when using computer tools. When it clicks a button or types text, the interface changes, but Claude doesn't inherently know how. A button click might navigate to a new page or open a menu. Without being able to "see" what happened, Claude can't determine if its action was successful or plan its next move effectively.

A computer tool call typing "Did you read @", then the returned screenshot showing "Did you re" in a browser text box.

This is why computer use tools automatically return screenshots after each action. Claude uses these visual snapshots to understand the new state of the environment and gauge its progress toward completing tasks.

Reading Before Writing

The same principle applies to file operations. Before Claude can modify code, it needs to understand what currently exists in the file. This might seem obvious, but it's a critical step that many developers overlook when building agents.

In a terminal, Claude reads 31 lines of main.py, then updates it with 5 additions adding an "/items" route returning items.

In this example, Claude first reads the contents of main.py to understand the current structure before safely adding new routes. This inspection step prevents errors and ensures the modifications fit properly with existing code.

Practical Applications

Environment inspection becomes especially valuable in complex workflows. Consider an agent that creates videos and posts them to social media. The agent might need to:

  • Generate video content using various tools
  • Verify the output quality and timing
  • Check that audio and visual elements align correctly
  • Confirm successful posting to social platforms

System Prompts for Inspection

You can guide Claude to inspect its environment through system prompts. For a video creation agent, you might include instructions like:

  • Use the bash tool to run whisper.cpp and generate caption files with timestamps to verify dialog placement
  • Use FFmpeg to extract screenshots from the video at regular intervals to confirm visual quality
  • Check file sizes and formats before attempting uploads

These inspection steps help Claude catch errors early and ensure the final output meets expectations. By building environment inspection into your agents, you create more reliable and self-correcting systems that can handle unexpected results gracefully.

Remember: every action an agent takes should be followed by some form of verification or inspection to confirm the desired outcome was achieved.