Loading
Loading

Extended thinking is Claude's advanced reasoning feature that gives the model time to think through complex problems before generating a response. When enabled, Claude produces a visible thinking process that users can examine to understand how the model approached their query.

Claude chat about closing JSON delimiters, with callouts labeling "User Query", "Thinking / Reasoning" and "Response".

This feature significantly improves Claude's ability to handle complex tasks with greater accuracy, but it comes with important trade-offs. You'll be charged for all tokens generated during the thinking phase, and the additional processing time increases response latency. The key is knowing when the improved intelligence justifies the extra cost and wait time.

When to Use Extended Thinking

The decision to enable extended thinking should be driven by your prompt evaluations. Here's the recommended approach:

  • Write and test your prompt without extended thinking first
  • Run evaluations to measure accuracy
  • If results aren't meeting your standards after prompt optimization efforts
  • Then consider enabling extended thinking as a solution

How Extended Thinking Changes Responses

Without extended thinking, Claude's response flow is straightforward - you send a user message with a text block and receive an assistant message with a text block in return.

Claude's reply to "Write a short guide on recursion" begins "Recursion is a powerful programming technique".

With extended thinking enabled, the response structure changes significantly. You'll receive an assistant message containing two distinct blocks:

With thinking, our server sends "Write a short guide on recursion" and Claude returns a thinking block then a text block.

  • A thinking block containing Claude's reasoning process
  • A text block with the final response

The Signature System

Each thinking block includes a cryptographic signature that serves an important security purpose. This signature ensures that the thinking text hasn't been modified when you include the message in future conversation turns.

Assistant message JSON with the highlighted "signature" key in the thinking block, its value a long truncated token.

Claude relies heavily on the thinking content for response generation, so preventing tampering is crucial for maintaining safe and consistent behavior. If you modify the thinking text, the signature validation will fail.

Redacted Thinking

Sometimes Claude's thinking process gets flagged by internal safety systems. When this happens, you'll receive a redacted thinking block instead of the raw thinking text.

Assistant message: a highlighted "redacted_thinking" block with encrypted "data", then a "text" block "A Guide to Recursion".

The redacted content contains the actual thinking text in encrypted form. While you can't read it, you can still include this block in future conversation turns so Claude doesn't lose context from its previous reasoning.

Implementation

To enable extended thinking in your code, you'll need to modify your chat function with two new parameters:

python
def chat(
    messages,
    system=None,
    temperature=1.0,
    stop_sequences=[],
    tools=None,
    thinking=False,
    thinking_budget=1024
):

The thinking budget represents the maximum tokens Claude can use for reasoning. The minimum allowed value is 1024 tokens. Importantly, your max_tokens parameter must exceed your thinking budget - if you set a thinking budget of 1024, max_tokens must be at least 1025.

In practice, you'll want a much larger buffer. For example, with a thinking budget of 1024 and max_tokens of 4000, Claude can use up to 1024 tokens for thinking and up to 2976 tokens for the actual response.

Add the thinking configuration to your API parameters when the feature is enabled:

python
if thinking:
    params["thinking"] = {
        "type": "enabled",
        "budget_tokens": thinking_budget
    }

Testing Redacted Responses

During development, you may want to test how your application handles redacted thinking blocks. You can force Claude to return a redacted response by including this special trigger string in your message:

TRIGGER_REDACTED_THINKING_46C9A13E193C177646C7398A98432ECCCE4C1253D5E2D82641AC0E52CC2876CB

This ensures your error handling works correctly when encountering redacted content in production.