Claude Academy
AI Fluency
Products
Resources
Search or ask
Loading
AI Fluency
Products
Resources
Courses
Quiz 9 of 9 · Claude with Google Cloud's Vertex AI
Final assessment quiz
Academy
/
Courses
/
Claude with Google Cloud's Vertex AI
Claude with Google Cloud's Vertex AI
Final assessment quiz
Quiz 9
20 min
Loading
Previous lesson
Quiz on agents and workflows
Up next
Completion badge
Quiz 9 of 9 · Claude with Google Cloud's Vertex AI
Final assessment quiz
Accessing Claude with the API
Accessing the API
Vertex AI Setup
Making a request
Multi-turn conversations
System prompts
Temperature
Response streaming
Controlling model output
Structured data
Quiz on accessing Claude with the API
Quiz
Prompt evaluation
Prompt evaluation
A typical eval workflow
Generating test datasets
Running the eval
Model based grading
Code based grading
Quiz on prompt evaluation
Quiz
Prompt engineering techniques
Prompt engineering
Being clear and direct
Being specific
Structure with XML tags
Providing examples
Quiz on prompt engineering techniques
Quiz
Tool use with Claude
Introducing tool use
Project overview
Tool functions
Tool schemas
Handling message blocks
Sending tool results
Multi-turn conversations with tools
Implementing multiple turns
Using multiple tools
The batch tool
Tools for structured data
The text edit tool
The web search tool
Quiz on tool use with Claude
Quiz
Retrieval Augmented Generation
Introducing Retrieval Augmented Generation
Text chunking strategies
Text embeddings
The full RAG flow
Implementing the RAG flow
BM25 lexical search
A Multi-index RAG pipeline
Reranking results
Contextual retrieval
Quiz on Retrieval Augmented Generation
Quiz
Features of Claude
Extended thinking
Image support
Citations
Prompt caching
Rules of prompt caching
Prompt caching in action
Quiz on features of Claude
Quiz
Model Context Protocol
Introducing MCP
MCP clients
Project setup
Defining tools with MCP
The server inspector
Implementing a client
Defining resources
Accessing resources
Defining prompts
Prompts in the client
MCP review
Quiz on Model Context Protocol
Quiz
Agents and workflows
Agents and workflows
Parallelization workflows
Chaining workflows
Routing workflows
Agents and tools
Environment inspection
Workflows vs agents
Quiz on agents and workflows
Quiz
Final assessment
Final assessment quiz
Quiz
Completion badge