Loading

Generating test datasets

Lesson 1215 min
Loading

Building a custom prompt evaluation workflow starts with creating a solid prompt and then generating test data to see how well it performs. Let's walk through setting up an evaluation system for a prompt that helps users write AWS-specific code.

Setting Up the Goal

Our prompt needs to assist users in writing three specific types of output for AWS use cases:

  • Python code
  • JSON configuration files
  • Regular expressions

The key requirement is that when a user requests help with a task, we return clean output in one of these formats without any extra explanations, headers, or footers.

The goal, input and output for the AWS code prompt, and the prompt labeled Prompt v1, which is shown in the code below.

Here's our initial prompt template:

python
prompt = f"""
Please provide a solution to the following task:
{task}
"""

Creating an Evaluation Dataset

An evaluation dataset contains inputs that we'll feed into our prompt to test its performance. For our case, we need an array of JSON objects where each object has a "task" property describing what we want Claude to accomplish.

JSON array of task objects, such as "Create a Python function to extract the AWS account ID from an ARN", then many more.

You can create datasets in two ways:

  • Assemble them manually
  • Generate them automatically using Claude

For automatic generation, using a faster model like Haiku makes sense since we're generating test data rather than production output.

Generating Test Data with Code

Let's build a function that asks Claude to generate test cases for us. The function will create a comprehensive prompt that requests specific types of AWS-related tasks.

Notebook cell that imports json and defines generate_dataset with the prompt shown in the code below.

Here's the core function structure:

python
def generate_dataset():
    prompt = """
    Generate an evaluation dataset for a prompt evaluation. The dataset will be used to evaluate prompts 
    that generate Python, JSON, or Regex specifically for AWS-related tasks. Generate an array of objects, 
    each representing task that requires Python, JSON, or a Regex to complete.
    
    Example output:
    ```json
    [
        {
            "task": "Description of task",
        },
        ...additional
    ]
    ```
    
    * Focus on tasks that can be solved by writing a single Python function, a single JSON object, or a single regex
    * Focus on tasks that do not require writing much code
    
    Please generate 3 objects.
    """

Implementing the Generation Logic

To get clean JSON output from Claude, we'll use the pre-filling technique with stop sequences:

python
    messages = []
    add_user_message(messages, prompt)
    add_assistant_message(messages, "```json")
    text = chat(messages, stop_sequences=["```"])
    return json.loads(text)

This approach ensures Claude starts its response with properly formatted JSON and stops at the closing markdown fence.

Testing and Saving the Dataset

After running the generation function, you should get back realistic test cases like:

  • Create a Python function to extract the AWS region from an ARN
  • Write a JSON configuration for an AWS Lambda function
  • Develop a regular expression to validate an AWS S3 bucket name

Notebook output with the three tasks in full, such as an S3 bucket name that is lowercase, alphanumeric and 3-63 characters.

Save your generated dataset to a file for easy reuse:

python
dataset = generate_dataset()

with open('dataset.json', 'w') as f:
    json.dump(dataset, f, indent=2)

This creates a dataset.json file in your notebook directory containing all your test cases, ready to use for prompt evaluation in the next steps of your workflow.