Loading

Handling message blocks

Lesson 257 min
Loading

When working with Claude's tool functionality, you'll encounter a new type of response structure that's different from the simple text responses you've seen before. Instead of just getting back a single text block, Claude can now return multi-block messages that contain both text and tool usage information.

Making Tool-Enabled API Calls

To enable Claude to use tools, you need to include a tools parameter in your API call. Here's how to structure the request:

python
messages = []
messages.append({
    "role": "user",
    "content": "What is the exact time, formatted as HH:MM:SS?"
})

response = client.messages.create(
    model=model,
    max_tokens=1000,
    messages=messages,
    tools=[get_current_datetime_schema],
)

The tools parameter takes a list of JSON schemas that describe the available functions Claude can call.

Understanding Multi-Block Messages

When Claude decides to use a tool, it returns an assistant message with multiple blocks in the content list. This is a significant change from the simple text-only responses you've worked with before.

An assistant message's Text Block and ToolUse Block with input date_format "%H:%M:%S"; blocks are also called "parts".

A multi-block message typically contains:

  • Text Block - Human-readable text explaining what Claude is doing (like "I can help you find out the current time. Let me find that information for you")
  • ToolUse Block - Instructions for your code about which tool to call and what parameters to use

The ToolUse block includes:

  • An ID for tracking the tool call
  • The name of the function to call (like "get_current_datetime")
  • Input parameters formatted according to your JSON schema
  • The type designation "tool_use"

Handling Message History with Multi-Block Content

Here's the critical part: Claude doesn't store conversation history, so you must manage it manually. When working with tool responses, you need to preserve the entire content structure, including all blocks.

Instead of just extracting text, you need to append the complete response content:

python
messages.append({
    "role": "assistant",
    "content": response.content
})

This preserves both the text block and the tool use block, maintaining the full conversation context for future API calls.

The Complete Flow

The tool usage process follows this pattern:

Notebook cell with add_user_message and add_assistant_message adding "role" and "content" dictionaries, and a chat function.

  1. Send user message with tool schema to Claude
  2. Receive multi-block assistant message (text + tool use)
  3. Extract tool call information and execute the function
  4. Send tool result back to Claude with complete message history
  5. Receive final response from Claude

Each step requires careful handling of the message structure to maintain conversation continuity. The key insight is that tool-enabled conversations involve more complex message formats, but the fundamental principle of maintaining complete message history remains the same.

Updating Helper Functions

If you've been using helper functions like add_user_message and add_assistant_message, you'll need to update them to handle multi-block content. The current versions likely only support single text blocks, but now they need to accommodate the more complex content structures that include tool use blocks.