Loading
Loading

Claude's vision capabilities let you include images in your messages and ask Claude to analyze them in sophisticated ways. You can ask Claude to describe image contents, compare multiple images, count objects, or perform complex visual analysis tasks.

Image Handling Basics

A slide with an older version of the image limits and token formula listed below, beside the base64 image block code also shown below.

When working with images in Claude, you need to understand several key limitations:

  • Up to 100 images across all messages in a single request
  • Max size of 10MB per image, measured after base64 encoding
  • When sending one image: max height/width of 8000px
  • When sending multiple images: max height/width of 2000px
  • Images can be included as base64 encoding only
  • Each image counts as tokens based on dimensions: tokens = ⌈width / 28⌉ × ⌈height / 28⌉

To include an image, you add an image block to your user message alongside text blocks. Here's the structure:

python
import base64

with open("image.png", "rb") as f:
    image_bytes = base64.standard_b64encode(
        f.read()
    ).decode("utf-8")

add_user_message(messages, [
    # Image Block
    {
        "type": "image",
        "source": {
            "type": "base64",
            "media_type": "image/png",
            "data": image_bytes,
        }
    },
    # Text Block
    {
        "type": "text",
        "text": "What do you see in this image?"
    }
])

Message Flow

User message with an image block of raw image data and a text block to Claude, whose reply begins "I see a tall tree".

The conversation works just like text-only interactions. Your server sends a user message containing both image and text blocks to Claude, and Claude responds with a text message analyzing the image.

Prompting Techniques

User message with a photo of 12 marbles and the counting question, then Claude's reply of 13 marbles marked with a red X.

The most important thing to understand about Claude's vision capabilities is that good prompting techniques are absolutely critical. Simple prompts often produce poor results, even with clear images.

For example, asking "How many marbles are in this image?" with an image containing 12 marbles might return an incorrect count of 13. You can dramatically improve accuracy by applying the same prompting engineering techniques you'd use for text:

  • Providing detailed guidelines and analysis steps
  • Using one-shot or multi-shot examples
  • Breaking down complex tasks into smaller steps

Step-by-Step Analysis

A marble photo and the step-by-step counting prompt go to Claude, whose reply "I count 12 marbles in this image" is correct.

Instead of a simple question, provide Claude with a methodology:

Analyze this image of marbles and determine the exact count using this methodology:
1. Begin by identifying each unique marble one at a time. Assign each a number as you identify it.
2. Verify your result by counting with a different method. Start from the bottom-left corner and work row by row, from left to right.

What is the exact, verified number of marbles in this image?

This structured approach helps Claude get the correct count of 12 marbles.

One-Shot Examples

An example photo labeled as 11 marbles, then a target photo; Claude correctly replies "I count 12 marbles in this image".

You can also use one-shot prompting by including multiple image-text pairs in a single message:

[Image of 11 marbles]
The image above has 11 marbles in it.

[Image of 12 marbles]  
How many marbles are in this image?

Providing an example significantly improves Claude's accuracy on the target image.

Real-World Example: Fire Risk Assessment

Annotated satellite photo of a house surrounded by dense trees, with arrows marking the three risk features listed below.

Here's a practical application: automating fire risk assessments for home insurance. Insurance companies often require homeowners to trim trees around their property to reduce wildfire risk. Instead of sending inspectors to each property, you can use satellite imagery with Claude.

The system analyzes satellite images to identify:

  • Dense, close-packed trees near the residence
  • Difficult access routes for emergency services
  • Branches overhanging the residence

Rather than a simple prompt like "provide a fire risk score," you create a detailed analysis framework:

Analyze the attached satellite image of a property with these specific steps:

1. Residence identification: Locate the primary residence on the property by looking for:
   - The largest roofed structure
   - Typical residential features (driveway connection, regular geometry)
   - Distinction from other structures (garages, sheds, pools)

2. Tree overhang analysis: Examine all trees near the primary residence:
   - Identify any trees whose canopy extends directly over any portion of the roof
   - Estimate the percentage of roof covered by overhanging branches (0-25%, 25-50%, 50-75%, 75%+)
   - Note particularly dense areas of overhang

3. Fire risk assessment: For any overhanging trees, evaluate:
   - Potential wildfire vulnerability (ember catch points, continuous fuel paths to structure)
   - Proximity to chimneys, vents, or other roof openings if visible
   - Areas where branches create a "bridge" between wildland vegetation and the structure

4. Defensible space identification: Assess the property's overall vegetative structure:
   - Identify if trees connect to form a continuous canopy over or near the home
   - Note any obvious fuel ladders (vegetation that can carry fire from ground to tree to roof)

5. Fire risk rating: Based on your analysis, assign a Fire Risk Rating from 1-4:
   - Rating 1 (Low Risk): No tree branches overhanging the roof, good defensible space around
   - Rating 2 (Moderate Risk): Minimal overhang (<25% of roof), some separation between tree canopies
   - Rating 3 (High Risk): Significant overhang (25-50% of roof), connected tree canopies, multiple points of vulnerability
   - Rating 4 (Severe Risk): Extensive overhang (>50% of roof), dense vegetation against structure

For each item above (1-5), write one sentence summarizing your findings, with your final response being the numerical rating.

This comprehensive prompt guides Claude through a systematic analysis, resulting in accurate and actionable fire risk assessments. When tested with a heavily tree-covered property, Claude correctly identified it as a "3 (High Risk)" due to significant tree overhang and connected canopies around the structure.

The key takeaway is that Claude's vision capabilities are powerful, but they require the same careful prompt engineering you'd use for any complex task. Invest time in creating detailed, structured prompts rather than relying on simple questions.