Loading

Implementing a client

Lesson 547 min
Loading

Now that we have our MCP server working, it's time to build the client side. The client is what allows our application to communicate with the MCP server and access its functionality.

Understanding the Client Architecture

Before diving into the code, let's clarify an important point about MCP projects. Normally, you'd implement either an MCP client or an MCP server - not both. We're building both in this project just so you can see how they work together.

Diagram of our server containing the MCP client, which connects both ways to a separate MCP server.

The MCP client consists of two main components:

  • MCP Client - A custom class we create to make using the session easier
  • Client Session - The actual connection to the server (part of the MCP Python SDK)

Diagram of mcp_client.py containing the MCP Client and the Client Session, which connects to a separate MCP server.

The client session requires resource cleanup when we're done with it, which is why we wrap it in our custom class. This handles connection management and cleanup automatically.

How the Client Fits Into Our Application

Remember our application flow? Our CLI code needs to interact with Claude in two key ways:

Sequence diagram of the application flow, highlighting where our CLI code uses the client to list tools and to call a tool.

The client enables both of these interactions by exposing the server's functionality to our codebase.

Implementing Core Client Functions

We need to implement two essential functions: list_tools and call_tool.

List Tools Function

This function gets all available tools from the server:

python
async def list_tools(self) -> list[types.Tool]:
    result = await self.session().list_tools()
    return result.tools

It's straightforward - we access our session (the connection to the MCP server), call the built-in list_tools function, and return the tools from the result.

Call Tool Function

This function executes a specific tool on the server:

python
async def call_tool(
    self, tool_name: str, tool_input: dict
) -> types.CallToolResult | None:
    return await self.session().call_tool(tool_name, tool_input)

We pass the tool name and input parameters (provided by Claude) to the server and return the result.

Testing the Client

To verify our implementation works, we can test it directly. The client file includes a testing harness that connects to the MCP server and runs commands against it. Have it call list_tools() and print the result:

python
async with MCPClient(
    command="uv", args=["run", "mcp_server.py"]
) as client:
    result = await client.list_tools()
    print(result)

Running uv run mcp_client.py should return a list of available tools with their descriptions and input schemas. You should see tools like read_doc_contents and edit_document that we defined in our server.

End-to-End Testing

Now that both the client and server are working, we can test the complete flow. Running our main application and asking Claude "What is the contents of the report.pdf document?" should:

  1. Send the list of available tools to Claude
  2. Claude decides to use the read_doc_contents tool
  3. Our client calls the tool on the server
  4. The server returns the document contents
  5. Claude responds with the information

The client acts as the bridge between your application code and the MCP server, making it easy to access server functionality without dealing with the low-level connection details directly.