Loading

Implementing the RAG flow

Lesson 3815 min
Loading

Now that we understand the RAG flow conceptually, let's implement it step by step using a practical example. We'll work through all five stages of the RAG process, from chunking text to finding relevant documents for user queries.

Setting Up the Vector Database

For this implementation, we'll use a custom VectorIndex class that provides the basic functionality we need for storing and searching embeddings. The class handles vector storage, distance calculations (using cosine similarity), and document retrieval.

The Five-Step RAG Implementation

Let's walk through each step of the RAG process:

Step 1: Chunk the Text by Section

First, we need to break our source document into manageable chunks. We'll use the same section-based chunking approach from earlier:

python
chunks = chunk_by_section(text)

This splits our report.md file into logical sections that we can process individually.

Step 2: Generate Embeddings for Each Chunk

Next, we convert each text chunk into a numerical embedding that captures its semantic meaning:

python
embeddings = generate_embedding(chunks)

These embeddings allow us to perform mathematical comparisons between different pieces of text.

Step 3: Store Embeddings in the Vector Database

Now we create our vector store and populate it with our embeddings and their associated text:

python
store = VectorIndex()

for embedding, chunk in zip(embeddings, chunks):
    store.add_vector(embedding, {"content": chunk})

Notice that we store both the embedding and the original text content. This is crucial because when we retrieve similar embeddings later, we need access to the actual text, not just the numerical vectors. The embedding alone isn't useful to us as developers - we need the human-readable content it represents.

Step 4: Generate an Embedding for the User Query

When a user asks a question, we need to convert their query into the same embedding space as our stored documents:

python
user_embedding = generate_embedding("What did the software engineering dept do last year?")

Step 5: Search for Relevant Documents

Finally, we search our vector store to find the most relevant chunks:

python
results = store.search(user_embedding, 2)

for doc, distance in results:
    print(distance, "\n", doc["content"][0:200], "\n")

This returns the two most similar chunks along with their cosine distance scores.

The user query vector "0.1, 0.89" goes to the vector database, which returns the "closest" vector, "0.295, 0.955".

The diagram above illustrates how the vector database processes a user query. When we ask a question, it gets converted to an embedding vector, and the database finds the stored vectors that are "closest" to it in the high-dimensional space.

Understanding the Results

When we run this example with the query about the software engineering department, we get back two relevant sections:

  • Section 2: Software Engineering - Project Phoenix Stability Enhancements (distance: 0.71)
  • Methodology section (distance: 0.72)

The lower the distance score, the more similar the content is to our query. Both results are relevant to our question about what the software engineering department accomplished.

Why Store Content with Embeddings

You might wonder why we store the original text alongside each embedding. The reason is practical: embeddings are just arrays of numbers that have no direct meaning to humans. When our search returns the most similar embeddings, we need the actual text content to understand what was found and to use it in generating responses.

Some implementations store just an ID that points back to the original text, but for simplicity, we're storing the content directly with each vector.

What's Next

This implementation covers the core RAG workflow, but there are still improvements we can make. In real-world applications, you might encounter scenarios where this basic approach doesn't work as expected, and we'll explore those refinements in upcoming sections.