Loading
Loading

Model Context Protocol (MCP) is a communication layer that provides Claude with context and tools without requiring you to write a bunch of tedious integration code. Instead of building every tool function yourself, MCP shifts that burden to specialized servers that handle the heavy lifting.

Our server's MCP Client connects to two MCP Servers that each hold tools, prompts and resources and call an outside service.

When you first encounter MCP, you'll see diagrams showing the basic architecture: an MCP Client (your server) connects to MCP Servers that contain tools, prompts, and resources. Each MCP Server acts as an interface to outside services like GitHub, AWS, or databases.

The Problem MCP Solves

Let's say you're building a chat interface where users can ask Claude about their GitHub data. A user might ask "What open pull requests are there across all my repositories?" To answer this, Claude needs tools that can access GitHub's API.

Mockup of the sample chat app: the user question quoted above, an AI reply showing three dots, and a Send button.

GitHub has massive functionality - repositories, pull requests, issues, projects, and much more. To handle all of GitHub's features, you'd need to create an incredible number of tool schemas and functions:

Our server holding eight GitHub tools such as get_repos and search_issues, each with its own schema and function.

This means writing, testing, and maintaining a lot of code for functions like:

  • get_repos()
  • list_repos()
  • create_repos()
  • search_issues()
  • update_issue()
  • create_issue()
  • get_issue()
  • create_file()

How MCP Changes This

MCP shifts the burden of tool definitions and execution from your server to MCP Servers. Instead of you writing all those GitHub integration tools, someone else creates an MCP Server for GitHub that contains all the necessary tools and functions.

Our server holds the get_repos tool with its "schema" and "fn", and exchanges messages with an empty MCP Server and Claude.

The MCP Server acts as a wrapper around the outside service, providing pre-built tools that you can use immediately. Your server becomes an MCP Client that connects to these specialized servers.

Our server talks both ways with Claude and a GitHub MCP server whose get_repos tool, a schema and a function, calls GitHub.

Who Creates MCP Servers

Anyone can create an MCP Server implementation. Often, service providers themselves will create official MCP implementations. For example, AWS might release their own official MCP Server with tools for their various services.

You can also create your own MCP Server to wrap access to any service you need to integrate with.

Common Questions

Question and answer table on who authors MCP Servers, how they differ from calling an API directly, and from tool use.

How is using an MCP Server different from calling a service's API directly?

MCP Servers provide tool schemas and functions already defined for you. If you call an API directly, you'll be writing those tool definitions yourself. MCP saves you that implementation work.

Aren't MCP Servers and tool use the same thing?

This is a common misconception. MCP Servers and tool use are complementary but different concepts. MCP Servers provide pre-built tool schemas and functions, while tool use is about how Claude actually calls those tools. MCP is really about who does the work of creating and maintaining the tool implementations.

The key benefit is that MCP Servers give you access to sophisticated integrations without having to build and maintain all that code yourself. You get the power of tool use with much less development overhead.