Loading
Loading

Now it's time to get hands-on with the Anthropic Python SDK and make your first request to Claude through Vertex AI. We'll walk through three essential steps: installing the SDK, creating a client, and making your first API call.

Installing the Anthropic Python SDK

First, you'll need to install the Anthropic SDK with Vertex AI support. In your Jupyter notebook, run this magic command:

bash
%pip install "anthropic[vertex]<1"

The [vertex] part ensures you get the specific components needed to connect to Google Cloud's Vertex AI platform.

Creating an API Client

Next, import and create a client instance specifically designed for Vertex AI:

python
from anthropic import AnthropicVertex

client = AnthropicVertex(region="global", project_id="your-project-id")
model = "claude-haiku-4-5@20251001"

Keep this model and package version for the whole course. Newer ones reject settings that later lessons teach, such as temperature and prefilled assistant messages.

You'll need to replace "your-project-id" with your actual Google Cloud project ID, which you can find in the Google Cloud Console's project selector. Setting the model as a variable saves you from typing it repeatedly throughout your notebooks.

Understanding the Create Function

The core of making requests to Claude is the create function, which requires three key parameters:

Annotated client.messages.create call with "model", "max_tokens" set to 1000 and "messages" parameters, described below.

  • model - The name of the Claude model you want to use
  • max_tokens - A safety limit on response length (Claude won't try to hit this target, it just won't exceed it)
  • messages - The conversation history you're sending to Claude

Think of max_tokens as a budget rather than a goal. If you set it to 1000, Claude will write whatever response it thinks is appropriate, but stop if it would exceed 1000 tokens.

Understanding Messages

Messages represent the back-and-forth conversation between you and Claude, just like in a chat application:

Chat window where the user message asks "What is quantum computing?" and the assistant message is the AI reply defining it.

There are two types of messages:

  • User messages - Content written by humans that you want to feed into Claude
  • Assistant messages - Content that Claude has generated and sent back to you

Making Your First Request

Here's how to structure a basic request:

python
message = client.messages.create(
    model=model,
    max_tokens=1000,
    messages=[
        {
            "role": "user",
            "content": "What is quantum computing? Answer in one sentence"
        }
    ]
)

Each message is a dictionary with a role (either "user" or "assistant") and content (the actual text).

Extracting the Response

When you run the request, you'll get back a complex response object with lots of metadata. To get just the text that Claude generated, use:

python
message.content[0].text

This gives you clean, readable output instead of the full response object with all its technical details. You'll use this pattern frequently when working with Claude's responses.