Loading
Loading

Now that we've built our MCP server, let's review the three core primitives and understand when to use each one. The key insight is understanding who controls each primitive and what purpose they serve in your application.

Tools, resources and prompts compared: Claude controls tools, our app controls resources, the user controls prompts.

Tools: Model-Controlled

Tools are controlled entirely by Claude. The AI model decides when to call these functions, and the results are used directly by Claude to accomplish tasks.

Use tools when you want to give Claude additional capabilities. For example, if you ask Claude to calculate the square root of 3 using JavaScript, Claude will automatically decide to use a JavaScript execution tool to provide an accurate answer.

Resources: App-Controlled

Resources are controlled by your application code. Your app decides when to fetch resource data and how to use it, typically for UI purposes or to add context to conversations.

Use resources when you need to get data into your app. Common examples include:

  • Populating autocomplete options in your UI
  • Adding context to messages before sending them to Claude
  • Displaying lists of available documents or files

In our project, we used resources to fetch autocomplete suggestions and to augment prompts with additional context.

Prompts: User-Controlled

Prompts are triggered by user actions. Users decide when to run these predefined workflows through UI interactions like button clicks, menu selections, or slash commands.

Use prompts for workflows that users should be able to trigger on demand. These are perfect for:

  • Predefined conversation starters
  • Common task templates
  • Specialized workflows optimized for specific use cases

Real-World Examples

You can see all three primitives in action on Claude's official interface. The conversation starter buttons below the chat input are examples of prompts - user-controlled workflows that begin predefined interactions.

Claude chat input with "Career chat" and "Connect apps" starter buttons and an open menu including "Add from Google Drive".

The "Add from Google Drive" option demonstrates resources in action. When you click this button, the application fetches a list of your documents and displays them in the UI. This is app-controlled behavior that serves the interface.

When you ask Claude to perform calculations or execute code, you're seeing tools at work. Claude automatically decides to use available tools like JavaScript execution to provide accurate results.

The three MCP server primitives compared: Claude controls tools, our app controls resources and the user controls prompts.

Choosing the Right Primitive

Here's a quick decision guide:

  • Need to extend Claude's capabilities? Use tools
  • Need data for your app's UI or context? Use resources
  • Want to offer predefined workflows to users? Use prompts

Remember, these are high-level guidelines to help you choose the right approach for your specific needs. Each primitive serves a different part of your application ecosystem - tools serve the model, resources serve your app, and prompts serve your users.