Loading
Loading

When building prompt evaluation workflows, grading systems provide objective signals about output quality. A grader takes model output and returns some kind of measurable feedback - typically a number between 1 and 10, where 10 represents high quality and 1 represents poor quality.

Types of Graders

Code, model and human graders compared; model and human graders can also compare two versions of an output, described below.

There are three main approaches to grading model outputs:

  • Code graders - Programmatically evaluate outputs using custom code
  • Model graders - Use another AI model to assess the quality
  • Human graders - Have people manually review and score outputs

Code Graders

Code graders let you implement any programmatic check you can imagine. Common uses include:

  • Checking output length
  • Verifying output does or doesn't contain certain words
  • Syntax validation for JSON, Python, or regex
  • Readability scores to ensure appropriate reading levels

Model Graders

Model graders offer tremendous flexibility by using an additional API call to evaluate outputs. They're useful for assessing:

  • Response quality
  • Quality of instruction following
  • Completeness
  • Helpfulness
  • Safety

Human Graders

Human graders provide the most flexibility but come with significant downsides. While humans can evaluate responses for any criteria imaginable, the process is time-consuming and tedious.

Defining Evaluation Criteria

"How will we know if our prompt is producing good outputs?" answered by the three criteria described below.

Before implementing any grader, you need clear evaluation criteria. For a code generation prompt, you might focus on:

  • Format - Should return only Python, JSON, or Regex without explanation
  • Valid Syntax - Produced code should have valid syntax
  • Task Following - Response should directly address the user's task with accurate code

"Format" and "Valid Syntax" are grouped under a code grader and "Task Following" under a model grader, as explained below.

The first two criteria work well with code graders, while task following is better suited for model graders due to their flexibility.

Implementing a Model Grader

Model graders are often the easiest to implement. Here's a basic structure:

python
def grade_by_model(test_case, output):
    eval_prompt = f"""
    You are an expert code reviewer. Evaluate this AI-generated solution.

    Task: {test_case["task"]}
    Solution: {output}

    Provide your evaluation as a structured JSON object with:
    - "strengths": An array of 1-3 key strengths
    - "weaknesses": An array of 1-3 key areas for improvement
    - "reasoning": A concise explanation of your assessment
    - "score": A number between 1-10
    """

    messages = []
    add_user_message(messages, eval_prompt)
    add_assistant_message(messages, "```json")
    eval_text = chat(messages, stop_sequences=["```"])
    return json.loads(eval_text)

The grading prompt asks for "strengths" and "weaknesses" arrays of 1 to 3, "reasoning", and a "score" from 1 to 10.

The grading prompt should be comprehensive and include:

  • Clear role definition for the grader
  • The original task
  • The AI-generated solution to evaluate
  • Specific output format requirements

Ask for more than just a score. Request strengths, weaknesses, and reasoning alongside the numerical score. This prevents the model from defaulting to middling scores like 6 and forces more thoughtful evaluation.

Integrating Graders into Your Workflow

Once you have a grader function, integrate it into your test case runner:

python
def run_test_case(test_case):
    output = run_prompt(test_case)
    
    # Call the model grader
    model_grade = grade_by_model(test_case, output)
    score = model_grade["score"]
    reasoning = model_grade["reasoning"]
    
    return {
        "output": output, 
        "test_case": test_case, 
        "score": score,
        "reasoning": reasoning
    }

After running all test cases, calculate an average score to get an objective metric for your prompt's performance:

python
from statistics import mean

def run_eval(dataset):
    results = []
    for test_case in dataset:
        result = run_test_case(test_case)
        results.append(result)
    
    average_score = mean([result["score"] for result in results])
    print(f"Average score: {average_score}")
    
    return results

This gives you a concrete number to focus on improving. While model graders can be somewhat capricious and might benefit from better guidance, they provide a starting point for objective evaluation that you can iterate on and improve.