Loading

Multi-turn conversations

Lesson 47 min
Loading

When working with the Anthropic API and Claude, there's a crucial concept you need to understand: Claude doesn't store any of your conversation history. Each request you make is completely independent, with no memory of previous exchanges.

Chat window: a user asks "What's quantum computing? Answer in one sentence." then "Write another sentence", each answered.

This means if you want to have a multi-turn conversation where Claude remembers context from earlier messages, you need to handle the conversation state yourself.

The Problem with Stateless Conversations

Let's say you ask Claude "What is quantum computing?" and get a good response. Then you follow up with "Write another sentence" - Claude has no idea what you're referring to. It will write a sentence about something completely random because it has no memory of the quantum computing discussion.

The Anthropic API and Claude do not store any messages, so to have a "conversation" you need the two things listed below.

How Multi-Turn Conversations Work

To maintain conversation context, you need to do two things:

  • Manually maintain a list of all messages in your code
  • Send the complete message history with every request

A user message goes to Claude, whose assistant reply starting "Quantum computing is a method" joins the message list.

Here's the flow that actually works:

  1. Send your initial user message to Claude
  2. Take Claude's response and add it to your message list as an assistant message
  3. Add your follow-up question as another user message
  4. Send the entire conversation history to Claude

Messages in request: the user question, Claude's assistant reply and the follow-up user message all go to Claude at once.

Building Helper Functions

To make conversation management easier, you can create three helper functions:

python
def add_user_message(messages, text):
    user_message = {"role": "user", "content": text}
    messages.append(user_message)

def add_assistant_message(messages, text):
    assistant_message = {"role": "assistant", "content": text}
    messages.append(assistant_message)

def chat(messages):
    message = client.messages.create(
        model=model,
        max_tokens=1000,
        messages=messages,
    )
    return message.content[0].text

Putting It All Together

Here's how you use these functions to maintain a conversation:

python
# Start with an empty message list
messages = []

# Add the initial user question
add_user_message(messages, "Define quantum computing in one sentence")

# Get Claude's response
answer = chat(messages)

# Add Claude's response to the conversation history
add_assistant_message(messages, answer)

# Add a follow-up question
add_user_message(messages, "Write another sentence")

# Get the follow-up response with full context
final_answer = chat(messages)

Now Claude will understand that "Write another sentence" refers to expanding on the quantum computing definition, because you've provided the complete conversation context.

Key Takeaways

Remember that every API call to Claude is independent. If you want conversational context, you must:

  • Store all messages locally in your application
  • Send the complete message history with each request
  • Properly format messages with "user" and "assistant" roles

These helper functions will be essential throughout your work with Claude, making it much easier to build applications that feel like natural conversations rather than isolated question-and-answer exchanges.