Loading

Multi-turn conversations with tools

Lesson 2710 min
Loading

When building applications with multiple tools, you need to handle scenarios where Claude might need to call several tools in sequence to answer a single user question. For example, if a user asks "What day is 103 days from today?", Claude needs to first get the current date, then add 103 days to it.

Four messages between our server and Claude, with the full message history omitted for clarity, described below.

This creates a multi-turn conversation pattern where Claude makes multiple tool requests before providing a final answer. Your application needs to handle this automatically.

The Multi-Turn Tool Pattern

Here's what happens behind the scenes when Claude needs multiple tools:

  1. User asks: "What day is 103 days from today?"
  2. Claude responds with a tool use block requesting get_current_datetime
  3. Your server calls the function and returns the result
  4. Claude realizes it needs more information and requests add_duration_to_datetime
  5. Your server calls that function and returns the result
  6. Claude now has enough information to provide the final answer

Diagram of the steps above as five messages between your server and Claude, using ToolUse and ToolResult blocks.

Building a Conversation Loop

To handle this pattern, you need a conversation loop that continues until Claude stops requesting tools:

python
def run_conversation(messages):
    while True:
        response = chat(messages)

        add_assistant_message(messages, response)

        # Pseudo code
        if response isn't asking for a tool:
            break

        tool_result_blocks = run_tools(response)
        add_user_message(messages, tool_result_blocks)
        
    return messages

The loop in the code above: if Claude isn't asking for a tool we have the final answer, otherwise run the tool and repeat.

Refactoring Helper Functions

Before implementing the conversation loop, you need to update your helper functions to handle multiple message blocks properly.

Updating Message Handlers

Your add_user_message and add_assistant_message functions currently assume they're always working with plain text. Update them to handle full message objects:

python
from anthropic.types import Message

def add_user_message(messages, message):
    user_message = {
        "role": "user",
        "content": message.content if isinstance(message, Message) else message
    }
    messages.append(user_message)

def add_assistant_message(messages, message):
    assistant_message = {
        "role": "assistant",
        "content": message.content if isinstance(message, Message) else message
    }
    messages.append(assistant_message)

This allows you to pass in either a string, a list of blocks, or a complete message object.

Updating the Chat Function

Modify your chat function to accept a list of tools and return the full message instead of just text:

python
def chat(messages, system=None, temperature=1.0, stop_sequences=[], tools=None):
    params = {
        "model": model,
        "max_tokens": 1000,
        "messages": messages,
        "temperature": temperature,
        "stop_sequences": stop_sequences,
    }
    
    if tools:
        params["tools"] = tools
        
    if system:
        params["system"] = system
        
    message = client.messages.create(**params)
    return message

Extracting Text from Messages

Since the chat function now returns full messages instead of just text, add a helper to extract text when needed:

python
def text_from_message(message):
    return "\n".join(
        [block.text for block in message.content if block.type == "text"]
    )

This function finds all text blocks in a message and joins them together, which is useful when you need to display the final response to users.

Why These Changes Matter

These refactoring steps prepare your code for the reality of tool-enabled conversations:

  • Multiple blocks per message - Claude's responses can contain both text and tool use blocks
  • Flexible message handling - Your functions can now work with various message formats
  • Full message preservation - You maintain all the information Claude provides, not just the text portions
  • Tool list support - Your chat function can now receive and use multiple tools

With these foundations in place, you're ready to implement the full conversation loop that handles multiple tool calls automatically, creating a seamless experience where Claude can use whatever tools it needs to answer user questions completely.