Loading
Loading

We're going to build a CLI-based chatbot that demonstrates how MCP clients and servers work together. This hands-on project will give you practical experience with both sides of the MCP architecture.

What We're Building

Our chatbot will allow users to interact with a collection of documents through natural language. The system consists of two main components:

  • An MCP client that handles user interactions and communicates with Claude
  • An MCP server that provides tools for reading and updating documents

Our server holds our MCP client, which talks both ways with our MCP server, whose tools read and update four documents.

The server will expose two tools to Claude:

  • Tool to read a document's contents
  • Tool to update a document's contents

All documents are stored in memory for simplicity - they include files like document.pdf, spreadsheet.xlsx, report.txt, and spec.md.

Important Architecture Note

In real-world projects, you typically implement either an MCP client or an MCP server, not both. You might build:

  • Just an MCP server to expose your service's capabilities to AI models
  • Just an MCP client to connect to existing MCP servers built by other developers

Diagram of our server containing the MCP client, which connects both ways to a separate MCP server.

We're building both components in this project purely for educational purposes - to understand how they communicate and work together.

Project Setup

Download cli_project.zip from the Downloads section at the end of this lesson and extract it to your preferred development directory. Open your code editor in the project folder.

Configuration

The project includes a README.md file with detailed setup instructions. You'll need to:

  1. Add your Anthropic API key to the .env file
  2. Install dependencies using either UV (recommended) or pip

The project README.md, with Step 1 to set ANTHROPIC_API_KEY in the .env file and Step 2 to install dependencies.

The .env file should contain:

bash
ANTHROPIC_API_KEY="your-api-key-here"

Running the Project

Once setup is complete, navigate to your project directory in the terminal and run:

bash
# If using UV (recommended)
uv run main.py

# If using standard Python
python main.py

You should see a chat prompt appear. Test it by asking a simple question like "what's 1+1?" to verify everything is working correctly.

The starter project already includes basic chat functionality with Claude. In the following videos, we'll add MCP server capabilities and document management features to create a fully functional document-aware chatbot.

Downloads

  • Starter project (cli_project.zip)

    The chatbot project you build on for the rest of this section.

    Download
  • Completed project (cli_project_COMPLETE.zip)

    The finished version, for checking your work.

    Download