Loading
Loading

Prompt caching is a feature that speeds up Claude's responses and reduces the cost of text generation by reusing computational work from previous requests. Instead of throwing away all the processing work after each request, Claude can save and reuse it when you send similar content again.

How Claude Normally Processes Requests

To understand prompt caching, let's first look at what happens during a typical request without caching enabled.

A usual request: our server sends Claude one user message, "Summarize this long text:" plus a text placeholder.

When you send a message to Claude, it doesn't immediately start generating a response. Instead, Claude performs extensive preprocessing work on your input:

Diagram marking the first three of Claude's four steps as work done on the input message only, before it returns a summary.

  • Tokenizes the prompt (breaks text into smaller units)
  • Creates embeddings for each token (mathematical representations)
  • Adds context based on surrounding text
  • Only then generates the actual output text

The four processing steps selected inside the Claude box, ready to be dragged into an empty dashed box labeled "Trash".

After sending you the response, Claude discards all this computational work. Everything gets thrown away, and Claude declares itself ready for the next request.

The Problem with Repeated Content

Here's where things get inefficient. Imagine you're having a conversation with Claude, so your follow-up request includes:

Follow up request with the same "Summarize this long text" message, Claude's summary, then "The summary needs more focus on".

  • The same original user message from before
  • Claude's previous response
  • Your new follow-up message

In the follow-up request, Claude points back to the repeated first user message "Summarize this long text" it just processed.

Claude has to reprocess that original message all over again, even though it just analyzed the exact same content moments earlier. As Claude might think: "I just processed that message and threw away all the work I did. I could have reused it!"

How Prompt Caching Solves This

Prompt caching changes this wasteful process. Instead of discarding the preprocessing work, Claude saves it in a cache.

Initial request passing through Claude's four steps to a summary reply, next to an empty Trash box and empty Cache box.

Here's how it works:

  1. Initial request: Claude processes your message and writes the computational work to a cache
  2. Follow-up requests: When Claude sees the same content again, it reads the previously processed work from the cache instead of starting over

Cache table pairing a user message that asks to summarize a long text with the saved tokenizing, embedding and context work.

The cache acts like a lookup table: "If I ever see this message again, I'll reuse this work I already did."

Key Benefits and Limitations

Claude writes the work done on the prompt "Please summarize this" to the cache, then reads it on the follow-up request.

Prompt caching offers several advantages:

  • Faster responses: Requests using cached content execute more quickly
  • Lower costs: You pay less for processing that reuses cached work
  • Automatic optimization: The initial request writes to cache, follow-up requests read from it

However, there are important limitations to keep in mind:

  • Short lifespan: Cache only lives for 5 minutes
  • Exact matches required: Only useful when you're repeatedly sending the same content
  • Common use case: This happens extremely frequently in conversational applications and document analysis workflows

Prompt caching is particularly valuable for applications where users frequently reference the same documents, continue conversations, or iterate on similar prompts within a short timeframe.