Loading

Prompt caching in action

Lesson 488 min
Loading

Prompt caching is a powerful optimization feature that makes requests cheaper and faster when you're repeatedly sending the same content to Claude. The initial request writes to the cache, and follow-up requests can read from it. The cache lives for 5 minutes and is extremely useful since many applications send identical tool schemas, system prompts, or message histories repeatedly.

Claude writes the work done on the prompt "Please summarize this" to the cache, then reads it on the follow-up request.

How Prompt Caching Works

When you mark content for caching, Claude processes it once and stores the result. Subsequent requests that include the exact same content can skip the processing step and read directly from the cache. This only works if the cached content is identical - even a single character change invalidates the cache.

You can set multiple cache breakpoints in a single request. The caching order follows this sequence:

  • Tool schemas
  • System prompt
  • Message history

Setting Up Tool Schema Caching

To cache tool schemas, you need to add a cache_control field to the last tool in your list. Here's the proper way to do it without modifying your original tool schemas:

python
if tools:
    tools_clone = tools.copy()
    last_tool = tools_clone[-1].copy()
    last_tool["cache_control"] = {"type": "ephemeral"}
    tools_clone[-1] = last_tool
    params["tools"] = tools_clone

This approach creates copies of both the tools list and the last tool schema before adding the cache control field. This prevents accidentally modifying your original tool definitions, which could cause issues if you reorder tools later.

System Prompt Caching

For system prompts, you need to structure the system parameter as a list with a text block that includes the cache control field:

python
if system:
    params["system"] = [
        {
            "type": "text",
            "text": system,
            "cache_control": {"type": "ephemeral"}
        }
    ]

Understanding Cache Behavior

When you make your first request with cacheable content, you'll see cache_creation_input_tokens in the usage field. This shows how many tokens Claude wrote to the cache. On subsequent requests with identical content, you'll see cache_read_input_tokens instead.

If you have both cached and new content in the same request, you might see both cache reads and cache writes. For example, if you keep the same tool schemas but change the system prompt, you'll read the tools from cache while writing the new system prompt to cache. You only get that partial read when the tools alone reach the minimum length, because a cache breakpoint whose content up to that point is under the minimum doesn't write anything.

Cache Invalidation

The cache is extremely sensitive to changes. Modifying even a single character in your tool schema description, system prompt, or any cached content will invalidate that cache entry. When this happens, Claude treats it as completely new content and creates a fresh cache entry.

This sensitivity means you should be thoughtful about what you cache. Tool schemas and system prompts that remain stable across many requests are ideal candidates. Dynamic content that changes frequently won't benefit from caching.

Practical Implementation

In practice, you'll want to build caching into your chat functions by default. Most applications use the same tool schemas and system prompts across multiple requests, making them perfect for caching. The performance and cost benefits are significant when you're making many requests with similar content.

Remember that caching is most valuable when you're repeatedly sending the same content. Since this happens extremely frequently in real applications - especially with tool schemas and system prompts - implementing caching early in your development process will pay dividends as your application scales.