Loading
Loading

Prompt engineering is about taking a prompt you've written and improving it to get more reliable, higher-quality outputs. This process involves iterative refinement - starting with a basic prompt, evaluating its performance, then systematically applying engineering techniques to improve it.

Prompt evaluation, automated testing of prompts, leads to prompt engineering practices such as structuring with XML tags.

The Iterative Improvement Process

The approach follows a clear cycle that you can repeat until you achieve your desired results:

Five prompt engineering steps, repeating the last two, and a note to use the improved eval pipeline in 001_prompting.ipynb.

  1. Set a goal - Define what you want your prompt to accomplish
  2. Write an initial prompt - Create a basic first attempt
  3. Evaluate the prompt - Test it against your criteria
  4. Apply prompt engineering techniques - Use specific methods to improve performance
  5. Re-evaluate - Verify that your changes actually improved the results

You repeat the last two steps until you're satisfied with the performance. Each iteration should show measurable improvement in your evaluation scores.

Example: Meal Planning for Athletes

Let's walk through a practical example. The goal is to create a prompt that generates a one-day meal plan for athletes based on their physical characteristics and requirements.

Input height 180cm, weight 75kg, goal "maintain weight and improve power", lactose intolerance, output about 3000 calories.

The prompt takes these inputs and should produce a comprehensive meal plan with caloric totals, macronutrient breakdowns, and specific meal details with portions and timing.

Setting Up the Evaluation Framework

To measure improvement systematically, you need a robust evaluation setup. The framework includes:

  • Dataset generation - Create test cases that represent real-world scenarios
  • Automated scoring - Use consistent criteria to evaluate outputs
  • Performance tracking - Monitor improvements across iterations

When setting up your evaluator, be mindful of API rate limits. Start with low concurrency (1-3 concurrent requests) and only increase if you don't encounter rate limiting errors.

Creating Your Initial Prompt

Start with something simple, even if you know it's not great. Here's an example of a basic first attempt:

What should this person eat?

- Height: {prompt_inputs["height"]}
- Weight: {prompt_inputs["weight"]}  
- Goal: {prompt_inputs["goal"]}
- Dietary restrictions: {prompt_inputs["restrictions"]}

This prompt is intentionally basic and will likely produce poor results. That's exactly what you want - a clear baseline to improve from.

Establishing Evaluation Criteria

Define specific criteria that your prompt should meet. For the meal planning example, good output should include:

  • Daily caloric total
  • Macronutrient breakdown
  • Meals with exact foods, portions, and timing

These criteria help the evaluation model grade outputs consistently and give you clear targets for improvement.

Measuring Baseline Performance

Run your initial prompt through the evaluation framework. Don't be discouraged by low scores - a score of 2.3 out of 10 is actually perfect for a starting point. It gives you plenty of room to demonstrate improvement.

Prompt Evaluation Report with 50 test cases, average score 2.3 of 10 and a 0.0 percent pass rate, then a row per case.

Analyzing Results

Most evaluation frameworks generate detailed reports showing how each test case performed. These reports typically include:

Prompt Evaluation Report with 50 test cases, average score 2.3 of 10 and a 0.0 percent pass rate, then a row per case.

  • Individual test case results - See exactly what the model produced
  • Scoring breakdown - Understand why certain outputs scored poorly
  • Reasoning - Get feedback on what's missing or incorrect

Use this detailed feedback to identify specific areas where your prompt needs improvement. Look for patterns across multiple test cases to understand systematic issues rather than one-off problems.

Next Steps

With your baseline established and evaluation framework in place, you're ready to start applying specific prompt engineering techniques. Each technique you apply should result in measurable improvement in your evaluation scores, moving you closer to your ideal output quality.

The key is to make one change at a time, evaluate the impact, then decide whether to keep the change or try a different approach. This systematic process ensures you understand which techniques work best for your specific use case.