Loading

Prompts in the client

Lesson 587 min
Loading

The final step in building our MCP client is implementing prompt functionality. This allows us to list all available prompts from the server and retrieve specific prompts with variables interpolated into them.

Implementing List Prompts

The list_prompts method is straightforward. We call the session's list prompts method and return the prompts:

python
async def list_prompts(self) -> list[types.Prompt]:
    result = await self.session().list_prompts()
    return result.prompts

Getting Individual Prompts

The get_prompt method is more interesting because it handles argument interpolation. When we request a specific prompt, we pass arguments that get injected into the prompt function. For example, if our server has a "format" prompt that expects a doc_id parameter, we provide that value in the arguments dictionary:

python
async def get_prompt(self, prompt_name, args: dict[str, str]):
    result = await self.session().get_prompt(prompt_name, args)
    return result.messages

The method returns messages that form a conversation ready to be fed directly into Claude.

How Prompt Arguments Work

When you define a prompt function in your MCP server, any parameters become available as interpolation variables. The arguments dictionary you pass to get_prompt provides values for these parameters. The server then generates the complete prompt with your values substituted in the appropriate places.

mcp_server.py code defining the "format" prompt: its doc_id argument is interpolated between document_id tags.

Testing the Implementation

Once implemented, you can test prompts through the CLI. When you type a forward slash, available prompts appear as commands. Selecting a prompt like "format" will prompt you to choose values for any required arguments (like selecting a document to format). The system then:

  1. Retrieves the prompt with your arguments interpolated
  2. Sends the complete prompt to Claude
  3. Claude executes any necessary tool calls to fulfill the request
  4. Returns the formatted result

MCP server code: @mcp.prompt names a "format" prompt that rewrites a document in Markdown, with a format_document function.

Prompts in Practice

Prompts define reusable sets of user and assistant messages that clients can invoke. They should be high-quality, well-tested, and relevant to your MCP server's purpose. Think of them as pre-built workflows that combine your server's tools and resources to accomplish specific tasks.

The prompt system creates a clean separation between the prompt logic (defined on the server) and the execution (handled by the client and Claude). This makes it easy to create sophisticated, multi-step workflows that users can trigger with simple commands.