Loading
Loading

Providing examples in your prompts is one of the most effective prompt engineering techniques you'll use. This approach, known as "one-shot" or "multi-shot" prompting, involves giving Claude sample input/output pairs to guide its responses.

How Examples Work

Let's look at a sentiment analysis example. Say you want Claude to categorize whether a tweet is positive or negative:

The prompt for the tweet quoted below: it wraps the tweet in input_tweet tags and asks for "Positive" or "Negative".

The challenge here is sarcasm. A tweet like "Yeah, sure, that was the best movie I've seen since 'Plan 9 from Outer Space'" appears positive on the surface, but it's actually sarcastic and negative (Plan 9 is famously terrible).

Adding Examples to Your Prompt

To handle this, you can add examples that show Claude how to respond correctly:

The sentiment prompt, now with two examples: "Great game tonight!" to "Positive" and a sarcastic tweet to "Negative".

The key elements are:

  • Clear introduction: "Here is a example input with an ideal response"
  • XML tags for structure: <sample_input> and <ideal_output>
  • Concrete examples that demonstrate the desired behavior

Handling Corner Cases

Multi-shot prompting shines when dealing with edge cases. For the sarcasm problem, you might add:

Be especially careful with tweets that contain sarcasm.
For example:
<sample_input>
Oh yeah, I really needed a flight delay tonight! Excellent!
</sample_input>
<ideal_output>
Negative
</ideal_output>

This gives Claude a clear pattern to recognize sarcastic content that might otherwise be misclassified.

Complex Output Formats

Examples are especially valuable when you need Claude to produce structured output like JSON objects or detailed reports. Instead of just describing the format, you show exactly what good output looks like.

Finding Good Examples from Evaluations

When running prompt evaluations, look for your highest-scoring outputs in the HTML report:

Prompt Evaluation Report, each row giving a meal plan test case, its criteria, Claude's output and a score, here 10 and 8.

Find examples that scored 10 (or your highest available score) and use those input/output pairs as examples in your prompt. This helps Claude understand what "perfect" looks like for your specific task.

Adding Context to Examples

For even better results, explain why an example is ideal. After showing the sample output, add a brief explanation:

</ideal_output>
This meal plan is well-structured, provides detailed information on food choices and quantities, and aligns with the athlete's goals and restrictions.

This reinforces the specific qualities that make the output valuable.

Best Practices

  • Use XML tags to clearly structure your examples
  • Start simple with one-shot prompting, then add more examples as needed
  • Focus on edge cases that Claude might struggle with
  • Include reasoning about why examples are good when possible
  • Test iteratively - add examples based on evaluation results

Examples are particularly powerful because they show rather than tell. Instead of trying to describe every nuance of what you want, you demonstrate it directly. This makes your prompts more reliable and helps Claude understand complex requirements that might be difficult to explain in words alone.