Claude Academy
AI Fluency
Products
Resources
Search or ask
Loading
AI Fluency
Products
Resources
Courses
Quiz 1 of 9 · Claude with Google Cloud's Vertex AI
Quiz on accessing Claude with the API
Academy
/
Courses
/
Claude with Google Cloud's Vertex AI
Claude with Google Cloud's Vertex AI
Quiz on accessing Claude with the API
Quiz 1
5 min
Loading
Previous lesson
Structured data
Next lesson
Prompt evaluation
Quiz 1 of 9 · Claude with Google Cloud's Vertex AI
Quiz on accessing Claude with the API
Accessing Claude with the API
Accessing the API
Vertex AI Setup
Making a request
Multi-turn conversations
System prompts
Temperature
Response streaming
Controlling model output
Structured data
Quiz on accessing Claude with the API
Quiz
Prompt evaluation
Prompt evaluation
A typical eval workflow
Generating test datasets
Running the eval
Model based grading
Code based grading
Quiz on prompt evaluation
Quiz
Prompt engineering techniques
Prompt engineering
Being clear and direct
Being specific
Structure with XML tags
Providing examples
Quiz on prompt engineering techniques
Quiz
Tool use with Claude
Introducing tool use
Project overview
Tool functions
Tool schemas
Handling message blocks
Sending tool results
Multi-turn conversations with tools
Implementing multiple turns
Using multiple tools
The batch tool
Tools for structured data
The text edit tool
The web search tool
Quiz on tool use with Claude
Quiz
Retrieval Augmented Generation
Introducing Retrieval Augmented Generation
Text chunking strategies
Text embeddings
The full RAG flow
Implementing the RAG flow
BM25 lexical search
A Multi-index RAG pipeline
Reranking results
Contextual retrieval
Quiz on Retrieval Augmented Generation
Quiz
Features of Claude
Extended thinking
Image support
Citations
Prompt caching
Rules of prompt caching
Prompt caching in action
Quiz on features of Claude
Quiz
Model Context Protocol
Introducing MCP
MCP clients
Project setup
Defining tools with MCP
The server inspector
Implementing a client
Defining resources
Accessing resources
Defining prompts
Prompts in the client
MCP review
Quiz on Model Context Protocol
Quiz
Agents and workflows
Agents and workflows
Parallelization workflows
Chaining workflows
Routing workflows
Agents and tools
Environment inspection
Workflows vs agents
Quiz on agents and workflows
Quiz
Final assessment
Final assessment quiz
Quiz
Completion badge