Claude Academy
AI Fluency
Products
Resources
Search
Loading
AI Fluency
Products
Resources
Courses
Quiz 8 of 9 · Claude with Google Cloud's Vertex AI
Quiz on agents and workflows
Academy
/
Courses
/
Claude with Google Cloud's Vertex AI
Claude with Google Cloud's Vertex AI
Quiz on agents and workflows
Quiz 8
5 min
Loading
Previous lesson
Workflows vs agents
Next lesson
Final assessment quiz
Quiz 8 of 9 · Claude with Google Cloud's Vertex AI
Quiz on agents and workflows
Accessing Claude with the API
Accessing the API
Vertex AI Setup
Making a request
Multi-turn conversations
System prompts
Temperature
Response streaming
Controlling model output
Structured data
Quiz on accessing Claude with the API
Quiz
Prompt evaluation
Prompt evaluation
A typical eval workflow
Generating test datasets
Running the eval
Model based grading
Code based grading
Quiz on prompt evaluation
Quiz
Prompt engineering techniques
Prompt engineering
Being clear and direct
Being specific
Structure with XML tags
Providing examples
Quiz on prompt engineering techniques
Quiz
Tool use with Claude
Introducing tool use
Project overview
Tool functions
Tool schemas
Handling message blocks
Sending tool results
Multi-turn conversations with tools
Implementing multiple turns
Using multiple tools
The batch tool
Tools for structured data
The text edit tool
The web search tool
Quiz on tool use with Claude
Quiz
Retrieval Augmented Generation
Introducing Retrieval Augmented Generation
Text chunking strategies
Text embeddings
The full RAG flow
Implementing the RAG flow
BM25 lexical search
A Multi-index RAG pipeline
Reranking results
Contextual retrieval
Quiz on Retrieval Augmented Generation
Quiz
Features of Claude
Extended thinking
Image support
Citations
Prompt caching
Rules of prompt caching
Prompt caching in action
Quiz on features of Claude
Quiz
Model Context Protocol
Introducing MCP
MCP clients
Project setup
Defining tools with MCP
The server inspector
Implementing a client
Defining resources
Accessing resources
Defining prompts
Prompts in the client
MCP review
Quiz on Model Context Protocol
Quiz
Agents and workflows
Agents and workflows
Parallelization workflows
Chaining workflows
Routing workflows
Agents and tools
Environment inspection
Workflows vs agents
Quiz on agents and workflows
Quiz
Final assessment
Final assessment quiz
Quiz
Completion badge