Claude Academy
Explore
Resources
Search
Loading
Explore
Resources
Courses
Quiz 6 of 9 · Claude on Google Cloud
Quiz on features of Claude
Academy
/
Courses
/
Claude on Google Cloud
Claude on Google Cloud
Quiz on features of Claude
Quiz 6
5 min
Answer these questions for Claude Haiku 4.5, the model this course uses.
Loading
Previous lesson
Prompt caching in action
Next lesson
Introducing MCP
Quiz 6 of 9 · Claude on Google Cloud
Quiz on features of Claude
Accessing Claude with the API
Accessing the API
Vertex AI Setup
Making a request
Multi-turn conversations
System prompts
Temperature
Response streaming
Controlling model output
Structured data
Quiz on accessing Claude with the API
Quiz
Prompt evaluation
Prompt evaluation
A typical eval workflow
Generating test datasets
Running the eval
Model based grading
Code based grading
Quiz on prompt evaluation
Quiz
Prompt engineering techniques
Prompt engineering
Being clear and direct
Being specific
Structure with XML tags
Providing examples
Quiz on prompt engineering techniques
Quiz
Tool use with Claude
Introducing tool use
Project overview
Tool functions
Tool schemas
Handling message blocks
Sending tool results
Multi-turn conversations with tools
Implementing multiple turns
Using multiple tools
The batch tool
Tools for structured data
The text edit tool
The web search tool
Quiz on tool use with Claude
Quiz
Retrieval Augmented Generation
Introducing Retrieval Augmented Generation
Text chunking strategies
Text embeddings
The full RAG flow
Implementing the RAG flow
BM25 lexical search
A Multi-index RAG pipeline
Reranking results
Contextual retrieval
Quiz on Retrieval Augmented Generation
Quiz
Features of Claude
Extended thinking
Image support
Citations
Prompt caching
Rules of prompt caching
Prompt caching in action
Quiz on features of Claude
Quiz
Model Context Protocol
Introducing MCP
MCP clients
Project setup
Defining tools with MCP
The server inspector
Implementing a client
Defining resources
Accessing resources
Defining prompts
Prompts in the client
MCP review
Quiz on Model Context Protocol
Quiz
Agents and workflows
Agents and workflows
Parallelization workflows
Chaining workflows
Routing workflows
Agents and tools
Environment inspection
Workflows vs agents
Quiz on agents and workflows
Quiz
Final assessment
Final assessment quiz
Quiz
Completion badge