Claude Academy
Explore
All resources
Search
Loading
Explore
All resources
Browse
Quiz 7 of 9 · Claude with Google Cloud's Vertex AI
Quiz on Model Context Protocol
Academy
/
Courses
/
Claude with Google Cloud's Vertex AI
Claude with Google Cloud's Vertex AI
Quiz on Model Context Protocol
Quiz 7
5 min
Loading
Previous lesson
MCP review
Next lesson
Agents and workflows
Quiz 7 of 9 · Claude with Google Cloud's Vertex AI
Quiz on Model Context Protocol
Accessing Claude with the API
Accessing the API
Vertex AI Setup
Making a request
Multi-turn conversations
System prompts
Temperature
Response streaming
Controlling model output
Structured data
Quiz on accessing Claude with the API
Quiz
Prompt evaluation
Prompt evaluation
A typical eval workflow
Generating test datasets
Running the eval
Model based grading
Code based grading
Quiz on prompt evaluation
Quiz
Prompt engineering techniques
Prompt engineering
Being clear and direct
Being specific
Structure with XML tags
Providing examples
Quiz on prompt engineering techniques
Quiz
Tool use with Claude
Introducing tool use
Project overview
Tool functions
Tool schemas
Handling message blocks
Sending tool results
Multi-turn conversations with tools
Implementing multiple turns
Using multiple tools
The batch tool
Tools for structured data
The text edit tool
The web search tool
Quiz on tool use with Claude
Quiz
Retrieval Augmented Generation
Introducing Retrieval Augmented Generation
Text chunking strategies
Text embeddings
The full RAG flow
Implementing the RAG flow
BM25 lexical search
A Multi-index RAG pipeline
Reranking results
Contextual retrieval
Quiz on Retrieval Augmented Generation
Quiz
Features of Claude
Extended thinking
Image support
Citations
Prompt caching
Rules of prompt caching
Prompt caching in action
Quiz on features of Claude
Quiz
Model Context Protocol
Introducing MCP
MCP clients
Project setup
Defining tools with MCP
The server inspector
Implementing a client
Defining resources
Accessing resources
Defining prompts
Prompts in the client
MCP review
Quiz on Model Context Protocol
Quiz
Agents and workflows
Agents and workflows
Parallelization workflows
Chaining workflows
Routing workflows
Agents and tools
Environment inspection
Workflows vs agents
Quiz on agents and workflows
Quiz
Final assessment
Final assessment quiz
Quiz
Completion badge