Claude Academy
Explore
Webinars
Loading
Quiz 3 of 9 · Claude on Google Cloud
Quiz on prompt engineering techniques
Academy
/
Courses
/
Claude on Google Cloud
Claude on Google Cloud
Quiz on prompt engineering techniques
Quiz 3
5 min
Loading
Previous lesson
Providing examples
Next lesson
Introducing tool use
Quiz 3 of 9 · Claude on Google Cloud
Quiz on prompt engineering techniques
Accessing Claude with the API
Accessing the API
Vertex AI Setup
Making a request
Multi-turn conversations
System prompts
Temperature
Response streaming
Controlling model output
Structured data
Quiz on accessing Claude with the API
Quiz
Prompt evaluation
Prompt evaluation
A typical eval workflow
Generating test datasets
Running the eval
Model based grading
Code based grading
Quiz on prompt evaluation
Quiz
Prompt engineering techniques
Prompt engineering
Being clear and direct
Being specific
Structure with XML tags
Providing examples
Quiz on prompt engineering techniques
Quiz
Tool use with Claude
Introducing tool use
Project overview
Tool functions
Tool schemas
Handling message blocks
Sending tool results
Multi-turn conversations with tools
Implementing multiple turns
Using multiple tools
The batch tool
Tools for structured data
The text edit tool
The web search tool
Quiz on tool use with Claude
Quiz
Retrieval Augmented Generation
Introducing Retrieval Augmented Generation
Text chunking strategies
Text embeddings
The full RAG flow
Implementing the RAG flow
BM25 lexical search
A Multi-index RAG pipeline
Reranking results
Contextual retrieval
Quiz on Retrieval Augmented Generation
Quiz
Features of Claude
Extended thinking
Image support
Citations
Prompt caching
Rules of prompt caching
Prompt caching in action
Quiz on features of Claude
Quiz
Model Context Protocol
Introducing MCP
MCP clients
Project setup
Defining tools with MCP
The server inspector
Implementing a client
Defining resources
Accessing resources
Defining prompts
Prompts in the client
MCP review
Quiz on Model Context Protocol
Quiz
Agents and workflows
Agents and workflows
Parallelization workflows
Chaining workflows
Routing workflows
Agents and tools
Environment inspection
Workflows vs agents
Quiz on agents and workflows
Quiz
Final assessment
Final assessment quiz
Quiz
Completion badge