Claude Academy
Explore
All resources
Search
Loading
Explore
All resources
Browse
Quiz 2 of 9 · Claude with Google Cloud's Vertex AI
Quiz on prompt evaluation
Academy
/
Courses
/
Claude with Google Cloud's Vertex AI
Claude with Google Cloud's Vertex AI
Quiz on prompt evaluation
Quiz 2
3 min
Loading
Previous lesson
Code based grading
Next lesson
Prompt engineering
Quiz 2 of 9 · Claude with Google Cloud's Vertex AI
Quiz on prompt evaluation
Accessing Claude with the API
Accessing the API
Vertex AI Setup
Making a request
Multi-turn conversations
System prompts
Temperature
Response streaming
Controlling model output
Structured data
Quiz on accessing Claude with the API
Quiz
Prompt evaluation
Prompt evaluation
A typical eval workflow
Generating test datasets
Running the eval
Model based grading
Code based grading
Quiz on prompt evaluation
Quiz
Prompt engineering techniques
Prompt engineering
Being clear and direct
Being specific
Structure with XML tags
Providing examples
Quiz on prompt engineering techniques
Quiz
Tool use with Claude
Introducing tool use
Project overview
Tool functions
Tool schemas
Handling message blocks
Sending tool results
Multi-turn conversations with tools
Implementing multiple turns
Using multiple tools
The batch tool
Tools for structured data
The text edit tool
The web search tool
Quiz on tool use with Claude
Quiz
Retrieval Augmented Generation
Introducing Retrieval Augmented Generation
Text chunking strategies
Text embeddings
The full RAG flow
Implementing the RAG flow
BM25 lexical search
A Multi-index RAG pipeline
Reranking results
Contextual retrieval
Quiz on Retrieval Augmented Generation
Quiz
Features of Claude
Extended thinking
Image support
Citations
Prompt caching
Rules of prompt caching
Prompt caching in action
Quiz on features of Claude
Quiz
Model Context Protocol
Introducing MCP
MCP clients
Project setup
Defining tools with MCP
The server inspector
Implementing a client
Defining resources
Accessing resources
Defining prompts
Prompts in the client
MCP review
Quiz on Model Context Protocol
Quiz
Agents and workflows
Agents and workflows
Parallelization workflows
Chaining workflows
Routing workflows
Agents and tools
Environment inspection
Workflows vs agents
Quiz on agents and workflows
Quiz
Final assessment
Final assessment quiz
Quiz
Completion badge