Claude Academy
AI Fluency
Products
Resources
Search or ask
Loading
AI Fluency
Products
Resources
Courses
Quiz 5 of 9 · Claude with Google Cloud's Vertex AI
Quiz on Retrieval Augmented Generation
Academy
/
Courses
/
Claude with Google Cloud's Vertex AI
Claude with Google Cloud's Vertex AI
Quiz on Retrieval Augmented Generation
Quiz 5
6 min
Loading
Previous lesson
Contextual retrieval
Next lesson
Extended thinking
Quiz 5 of 9 · Claude with Google Cloud's Vertex AI
Quiz on Retrieval Augmented Generation
Accessing Claude with the API
Accessing the API
Vertex AI Setup
Making a request
Multi-turn conversations
System prompts
Temperature
Response streaming
Controlling model output
Structured data
Quiz on accessing Claude with the API
Quiz
Prompt evaluation
Prompt evaluation
A typical eval workflow
Generating test datasets
Running the eval
Model based grading
Code based grading
Quiz on prompt evaluation
Quiz
Prompt engineering techniques
Prompt engineering
Being clear and direct
Being specific
Structure with XML tags
Providing examples
Quiz on prompt engineering techniques
Quiz
Tool use with Claude
Introducing tool use
Project overview
Tool functions
Tool schemas
Handling message blocks
Sending tool results
Multi-turn conversations with tools
Implementing multiple turns
Using multiple tools
The batch tool
Tools for structured data
The text edit tool
The web search tool
Quiz on tool use with Claude
Quiz
Retrieval Augmented Generation
Introducing Retrieval Augmented Generation
Text chunking strategies
Text embeddings
The full RAG flow
Implementing the RAG flow
BM25 lexical search
A Multi-index RAG pipeline
Reranking results
Contextual retrieval
Quiz on Retrieval Augmented Generation
Quiz
Features of Claude
Extended thinking
Image support
Citations
Prompt caching
Rules of prompt caching
Prompt caching in action
Quiz on features of Claude
Quiz
Model Context Protocol
Introducing MCP
MCP clients
Project setup
Defining tools with MCP
The server inspector
Implementing a client
Defining resources
Accessing resources
Defining prompts
Prompts in the client
MCP review
Quiz on Model Context Protocol
Quiz
Agents and workflows
Agents and workflows
Parallelization workflows
Chaining workflows
Routing workflows
Agents and tools
Environment inspection
Workflows vs agents
Quiz on agents and workflows
Quiz
Final assessment
Final assessment quiz
Quiz
Completion badge