Claude Academy
AI Fluency
Products
Resources
Search
Loading
AI Fluency
Products
Resources
Courses
Quiz 4 of 9 · Claude with Google Cloud's Vertex AI
Quiz on tool use with Claude
Academy
/
Courses
/
Claude with Google Cloud's Vertex AI
Claude with Google Cloud's Vertex AI
Quiz on tool use with Claude
Quiz 4
5 min
Loading
Previous lesson
The web search tool
Next lesson
Introducing Retrieval Augmented Generation
Quiz 4 of 9 · Claude with Google Cloud's Vertex AI
Quiz on tool use with Claude
Accessing Claude with the API
Accessing the API
Vertex AI Setup
Making a request
Multi-turn conversations
System prompts
Temperature
Response streaming
Controlling model output
Structured data
Quiz on accessing Claude with the API
Quiz
Prompt evaluation
Prompt evaluation
A typical eval workflow
Generating test datasets
Running the eval
Model based grading
Code based grading
Quiz on prompt evaluation
Quiz
Prompt engineering techniques
Prompt engineering
Being clear and direct
Being specific
Structure with XML tags
Providing examples
Quiz on prompt engineering techniques
Quiz
Tool use with Claude
Introducing tool use
Project overview
Tool functions
Tool schemas
Handling message blocks
Sending tool results
Multi-turn conversations with tools
Implementing multiple turns
Using multiple tools
The batch tool
Tools for structured data
The text edit tool
The web search tool
Quiz on tool use with Claude
Quiz
Retrieval Augmented Generation
Introducing Retrieval Augmented Generation
Text chunking strategies
Text embeddings
The full RAG flow
Implementing the RAG flow
BM25 lexical search
A Multi-index RAG pipeline
Reranking results
Contextual retrieval
Quiz on Retrieval Augmented Generation
Quiz
Features of Claude
Extended thinking
Image support
Citations
Prompt caching
Rules of prompt caching
Prompt caching in action
Quiz on features of Claude
Quiz
Model Context Protocol
Introducing MCP
MCP clients
Project setup
Defining tools with MCP
The server inspector
Implementing a client
Defining resources
Accessing resources
Defining prompts
Prompts in the client
MCP review
Quiz on Model Context Protocol
Quiz
Agents and workflows
Agents and workflows
Parallelization workflows
Chaining workflows
Routing workflows
Agents and tools
Environment inspection
Workflows vs agents
Quiz on agents and workflows
Quiz
Final assessment
Final assessment quiz
Quiz
Completion badge