The hybrid retrieval approach we've built works well, but it still has some rough edges. When we search for "what did the eng team do with INC-2023-Q4-011?", we'd expect the Software Engineering section to rank higher since it specifically mentions the engineering team and the incident. However, the Cybersecurity section still comes first.
This is where re-ranking comes in - a post-processing technique that can significantly improve retrieval accuracy.
How Re-ranking Works
Re-ranking adds an extra step after your hybrid search process. Instead of just returning the merged results from your vector and BM25 indexes, you pass those results through an LLM for intelligent reordering.

The process is straightforward:
- Run your existing hybrid search (vector + BM25)
- Merge the results as before
- Send the merged results to Claude with a re-ranking prompt
- Get back a reordered list of the most relevant documents
The Re-ranking Prompt
The prompt structure is simple but effective. You provide Claude with the user's question and all the candidate documents, then ask it to return the most relevant ones in order of decreasing relevance.
You are about to be given a set of documents, along with an id of each.
Your task is to select the {k} most relevant documents to answer the user's question.
Here is the user's question:
<question>
{query_text}
</question>
Here are the documents to select from:
<documents>
{joined_docs}
</documents>
Respond in the following format:
```json
{
"document_ids": str[] # List document ids, {k} elements long, sorted in order of decreasing relevance
}
```Efficiency Considerations
A key optimization is using document IDs instead of asking Claude to return full text chunks. If you asked Claude to return the complete text of each relevant document, you'd waste time waiting for it to copy large amounts of text.

Instead, assign each text chunk a unique ID ahead of time, then ask Claude to return just those IDs in the preferred order. This makes the re-ranking process much faster while still giving you the reordered results you need.
Implementation
The re-ranker function gets called automatically after your initial hybrid search completes. Here's the basic structure:
def reranker_fn(docs, query_text, k):
joined_docs = "\n".join([
f"""
<document>
<document_id>{doc["id"]}</document_id>
<document_content>{doc["content"]}</document_content>
</document>
"""
for doc in docs
])
# Build prompt with user question and documents
# Send to Claude with JSON response format
# Parse and return reordered document IDsYou can integrate this into your retriever by passing the re-ranker function as a parameter:
retriever = Retriever(bm25_index, vector_index, reranker_fn=reranker_fn)Results
The re-ranking approach shows clear improvements. When testing the query "what did the eng team do with INC-2023-Q4-011?", the Software Engineering section now correctly appears first, ahead of the Cybersecurity section. Claude successfully identified that the user was specifically asking about the engineering team's involvement with the incident.
Trade-offs
Re-ranking comes with trade-offs to consider:
- Increased latency: You now need to wait for an additional LLM call to complete
- Improved accuracy: The LLM can understand context and intent better than pure similarity scores
- Cost considerations: Each search now requires an LLM API call
For many applications, the accuracy improvement justifies the additional latency and cost, especially when precise retrieval is critical for your use case.