Loading
Loading

When building chat applications with Claude, there's a significant user experience challenge: responses can take 10-30 seconds to generate, leaving users staring at a loading spinner. The solution is response streaming, which lets users see text appear chunk by chunk as Claude generates it, creating a much more responsive feel.

Chat app sends "What is quantum computing?" to our server, which relays it to Claude and gets an assistant message back.

The Problem with Standard Responses

In a typical chat setup, your server sends a user message to Claude and waits for the complete response before sending anything back to the client. This creates an awkward delay where users have no feedback that anything is happening.

Our server passes "What is quantum computing?" to Claude, which can take 10-30s, while the app's AI reply shows three dots.

How Streaming Works

With streaming enabled, Claude immediately sends back an initial response indicating it has received your request and is starting to generate text. Then you receive a series of events, each containing a small piece of the overall response.

Claude replies to "What is quantum computing?" with an initial response, then the events "Quantum", "computing" and "is".

Your server can forward these text chunks to your client application as they arrive, allowing users to see the response building up word by word. All of these events are part of a single request to Claude.

Understanding Stream Events

When you enable streaming, Claude sends back several types of events:

  • MessageStart - A new message is being sent
  • ContentBlockStart - Start of a new block containing text, tool use, or other content
  • ContentBlockDelta - Chunks of the actual generated text
  • ContentBlockStop - The current content block has been completed
  • MessageDelta - The current message is complete
  • MessageStop - End of information about the current message

The stream event types listed above arriving in order from Claude, with ContentBlockDelta repeated three times.

The ContentBlockDelta events contain the actual generated text that you'll want to display to users.

Basic Streaming Implementation

To enable streaming, add stream=True to your messages.create call:

python
messages = []
add_user_message(messages, "Write a 1 sentence description of a fake database")

stream = client.messages.create(
    model=model,
    max_tokens=1000,
    messages=messages,
    stream=True
)

for event in stream:
    print(event)

Notebook output for the streaming code above, starting with a RawMessageStartEvent and then a RawContentBlockStartEvent.

Simplified Text Streaming

Rather than manually parsing events, you can use the SDK's simplified streaming interface that extracts just the text content:

python
with client.messages.stream(
    model=model,
    max_tokens=1000,
    messages=messages
) as stream:
    for text in stream.text_stream:
        print(text, end="")

This approach automatically filters out everything except the actual text content, which is usually what you need for displaying responses to users.

Getting the Final Message

While streaming is great for user experience, you often need the complete message for storage or further processing. After streaming completes, you can get the assembled final message:

python
with client.messages.stream(
    model=model,
    max_tokens=1000,
    messages=messages
) as stream:
    for text in stream.text_stream:
        pass  # Send to client in real application
    
    final_message = stream.get_final_message()

This gives you both the streaming capability for user experience and the complete message object for database storage or conversation history.

Practical Considerations

Each text chunk in the stream can contain multiple words or even complete sentences - you're not guaranteed to receive exactly one word per event. The chunk size depends on how quickly Claude generates each portion of text.

In production applications, you'll typically forward these text chunks immediately to your client application through WebSockets or Server-Sent Events, allowing users to see responses appear in real-time while maintaining the complete conversation history on your server.