Loading
Loading

When building AI applications, you'll often need different approaches for different types of user requests. A routing workflow solves this by categorizing user input first, then directing it to specialized processing pipelines.

The Problem with One-Size-Fits-All Prompts

Consider a social media marketing tool that generates video scripts from user topics. If someone enters "programming" versus "surfing", you'd want very different outputs:

  • Programming topic - Educational script with clear definitions, examples, and structured explanations
  • Surfing topic - Entertainment-focused script with engaging hooks and trendy language, not technical definitions

Video scripts for the topics Programming and Surfing, each in five timed segments from 0-3 to 25-35 seconds.

Using the same generic prompt for both topics would produce mediocre results that don't match the content's natural style.

Setting Up Content Categories

Start by defining the different types of content your application might need to handle. For video scripts, you might use categories like:

  • Entertainment
  • Educational
  • Comedy
  • Personal vlog
  • Reviews
  • Storytelling

Table giving a script generation prompt for each of the six video genres, including comedy, reviews and storytelling.

Creating Specialized Prompts

For each category, write a specific prompt that captures the right tone and approach. Here's what the educational prompt might look like:

Develop a clear, engaging script about [TOPIC] that transforms complex information into digestible insights using relatable examples and thought-provoking questions.

Compare that to an entertainment prompt:

Write a high-energy, culturally-relevant script about [TOPIC] using trendy language and engaging hooks that balance entertainment value with insider insights.

The Two-Step Process

A routing workflow uses two separate calls to Claude:

Step 1: Categorization

Send the user's topic to Claude with a categorization prompt asking it to classify the content type.

User message asking Claude to categorize the video topic "Python functions", and the assistant message reply "Educational".

For example, "Python functions" would likely be categorized as "Educational".

Step 2: Specialized Processing

Based on Claude's categorization, use the appropriate specialized prompt to generate the actual content.

Server sends Claude the educational prompt with Python functions as the topic, and Claude replies with a placeholder script.

Routing Workflow Architecture

The general pattern looks like this:

Routing diagram: a router sends user input to only one of three pipelines of workflow, prompt, tools, etc, described below.

  1. User provides input
  2. Router (usually Claude) categorizes the request
  3. Input gets forwarded to exactly one specialized pipeline
  4. Each pipeline has its own workflow, prompts, or tools

Key Benefits

  • Better output quality - Each category gets prompts designed for that specific use case
  • Specialized tools - Different categories can use different APIs, databases, or processing steps
  • Scalable design - Easy to add new categories without affecting existing ones
  • Cost efficiency - Only run the processing that's actually needed

When to Use Routing

Routing workflows work best when:

  • Your application handles distinctly different types of requests
  • Different request types need different processing approaches
  • You want to optimize for quality over simplicity
  • You can clearly define 3-10 meaningful categories

The upfront complexity of building multiple specialized pipelines pays off with significantly better results than trying to handle everything with a single generic approach.