Loading
Loading

After Claude requests a tool call, you need to execute the function and send the results back. This completes the tool use workflow by providing Claude with the information it requested.

Running the Tool Function

When Claude responds with a tool use block, you extract the input parameters and call your function. Here's how to access the tool parameters:

python
# Access the tool use block
tool_use_block = response.content[1]

# Get the input parameters
input_params = tool_use_block.input

# Call your function with the parameters
result = get_current_datetime(**input_params)

The double asterisk (**) unpacks the dictionary into keyword arguments that your function expects.

Tool Result Block

After running the tool, you send the results back to Claude using a tool result block. This block has several important properties:

Example tool result JSON with type "tool_result", content "12:47:13", is_error False and a matching tool_use_id.

  • tool_use_id - Must match the ID from the original tool use block
  • content - The output from your tool function, converted to a string
  • is_error - Set to true if an error occurred during execution

Handling Multiple Tool Calls

Claude can request multiple tool calls in a single response. For example, if a user asks "What's 10 + 10 and what's 30 + 30?", Claude might send two separate tool use blocks:

Claude sends calculator tool use blocks ab3 for 10 + 10 and po9 for 30 + 30; results return as po9 output 60 then ab3 20.

Each tool use block gets a unique ID, and you must match these IDs when sending back results:

Claude returns tool uses ab3 for 10 + 10 and po9 for 30 + 30; our server replies po9 output 60, then ab3 output 20.

This ID system ensures Claude can correctly match each result with its corresponding request, even if the results arrive in a different order.

Sending the Follow-up Request

Your follow-up request to Claude must include the complete conversation history plus the new tool result:

python
messages.append({
    "role": "user",
    "content": [{
        "type": "tool_result",
        "tool_use_id": response.content[1].id,
        "content": result,
        "is_error": False
    }]
})

The conversation flow looks like this:

Our server sends Claude the tool schema, the question "Whats the current time?", the tool use and tool result blocks.

Remember to include the tool schema in your follow-up request, even though Claude probably won't need to call tools again. Claude needs the schema to understand the tool references in the conversation history.

Complete Workflow

Here's the full process:

  1. User asks a question requiring tool use
  2. Claude responds with a tool use block
  3. You execute the requested tool function
  4. You send a follow-up request with the tool result
  5. Claude provides a final answer using the tool output

The final request includes your complete message history, the tool result block, and the tool schema. Claude then responds with a regular text message that incorporates the information from your tool execution.