Loading

Structure with XML tags

Lesson 197 min
Loading

When you're building prompts that include a lot of content, Claude can sometimes struggle to understand which pieces of text belong together or what different sections are supposed to represent. XML tags provide a simple way to add structure and clarity to your prompts, especially when you're interpolating large amounts of data.

Why Structure Matters

Consider a prompt where you need to analyze 20 pages of sales records. Without clear boundaries, Claude might have trouble distinguishing between your instructions and the actual data you want analyzed.

A prompt with no XML tags: it asks for a decision report, interpolates sales_records, then lists five numbered steps.

The example above shows how unclear boundaries can make it difficult for Claude to parse your intent. By wrapping different content sections in XML tags, you create clear delimiters that help Claude understand the structure of your prompt.

Using XML Tags for Clarity

XML tags act as containers that separate distinct portions of your prompt. You can create custom tag names that describe the content they contain:

Prompt for a one page decision report on a 30% sales drop, with the records in sales_records tags and five analysis steps.

In this case, wrapping the sales data in <sales_records> tags makes it immediately clear what that content represents. The tag name itself provides context about the data type.

A Practical Example

Here's a more dramatic example that shows why structure matters. On the left, you have a debugging request with mixed code and documentation:

The same debugging prompt twice: "Not Great" with code and docs run together, and "Better" with my_code and docs tags.

Without clear boundaries, Claude has to guess which parts are the buggy code and which parts are documentation. The improved version on the right uses XML tags to separate these concerns:

<my_code>
from datavortex import Pipeline, DataSource

def process_data(input_file, output_file):
    pipeline = Pipeline()
    source = DataSource.from_csv(input_file)
</my_code>

<docs>
# Creating a data source from data vortex
csv_source = DataSource.from_csv("data.csv")
</docs>

Now Claude can easily identify what needs debugging versus what serves as reference material.

Applying Structure to Your Prompts

Even when your interpolated content isn't massive, XML tags can still improve clarity. For example, when generating meal plans, you might group athlete information together:

<athlete_information>
- Height: {prompt_inputs["height"]}
- Weight: {prompt_inputs["weight"]}
- Goal: {prompt_inputs["goal"]}
- Dietary restrictions: {prompt_inputs["restrictions"]}
</athlete_information>

This makes it explicit that these values represent external input about the athlete, rather than part of your instructions.

Key Benefits

  • Most useful when including large amounts of context or data
  • Help serve as clear delimiters for Claude to parse different content types
  • Improve Claude's ability to understand the relationship between different parts of your prompt
  • Make your prompts more maintainable and easier to debug

XML tags are particularly valuable when you're working with complex prompts that mix instructions, data, examples, and other content types. The clearer you can make the structure, the better Claude can understand and respond to your specific needs.