Loading
Loading

When you need Claude to generate structured data like JSON, Python code, or bulleted lists, you'll often run into a common problem: Claude wants to be helpful and add explanatory text around your content. While this is usually great, sometimes you need just the raw data with nothing else.

EventBridge Rule Generator app: input "Rule to monitor EC2 instances", a Generate button, and clean JSON with a copy button.

Consider building a web app that generates AWS EventBridge rules. Users enter a description, click generate, and expect to see clean JSON they can immediately copy and use. If Claude returns the JSON wrapped in markdown code blocks with explanatory headers and footers, users can't simply hit "copy all" - they'd have to manually select just the JSON portion.

Claude is asked for a user profile as JSON, a bulleted list of tasks and Python for data analysis, and returns only that.

This pattern shows up whenever you're generating structured data. Claude naturally wants to explain its work, but in many cases, you want only the content you're asking for and nothing else.

Claude is asked for a user profile as JSON, a bulleted list of tasks and Python for data analysis, and returns only that.

Combining Stop Sequences with Assistant Message Prefilling

The solution combines two techniques we've covered: stop sequences and assistant message prefilling. Here's how it works in practice:

python
messages = []

add_user_message(messages, "Generate a very short event bridge rule as json")
add_assistant_message(messages, "```json")

text = chat(messages, stop_sequences=["```"])

When you run this code, you get back just the JSON content without any markdown formatting or additional commentary.

How It Works Behind the Scenes

A stop sequence and a prefilled assistant message that opens a json block make Claude write only the JSON, not a description.

Here's what happens when Claude processes your request:

  1. Claude reads your user message and thinks "I need to write a full rule and probably describe it"
  2. It sees the prefilled assistant message and assumes it already started writing the JSON markdown block
  3. Claude thinks "Oh, I've already started the JSON part, so I just need to write the actual JSON content"
  4. It generates the JSON content
  5. When Claude tries to close the markdown block with ```, it hits the stop sequence and generation stops immediately

The result is that you get everything between the prefilled start and the stop sequence - exactly the content you wanted.

Cleaning Up the Output

The returned text might have some extra newlines, but you can easily clean this up:

python
import json

# Parse as JSON to validate and format
parsed_json = json.loads(text.strip())

This technique works for any structured data format, not just JSON. Whether you're generating Python code, bulleted lists, or any other specific content format, you can use assistant message prefilling to start the response and stop sequences to end it exactly where you want.

This approach gives you precise control over Claude's output format, ensuring your applications get clean, usable data without extra formatting or commentary that might interfere with downstream processing.