Text chunking is one of the most critical steps in building a RAG (Retrieval Augmented Generation) pipeline. How you break up your documents directly impacts the quality of your entire system. A poor chunking strategy can lead to irrelevant context being inserted into your prompts, causing your AI to give completely wrong answers.

Consider this example: you have a document with sections on medical research and software engineering. If you chunk poorly, a user asking "How many bugs did engineers fix this year?" might get information about medical research instead of software engineering, simply because the medical section happened to contain the word "bug" in a different context.

This demonstrates why chunking strategy matters so much. The goal is to create chunks that maintain semantic coherence and provide meaningful context when retrieved.

Three Main Chunking Strategies

There are three primary approaches to chunking text, each with distinct advantages and trade-offs:
- Size-based: Divide text into strings of equal length
- Structure-based: Split based on document structure (headers, paragraphs, sections)
- Semantic-based: Group related sentences or sections using NLP techniques
Size-Based Chunking
Size-based chunking is the most straightforward approach. You simply divide your document into chunks of approximately equal character or word count. It's easy to implement and works reliably across different document types.

However, this approach has clear downsides. Words get cut off mid-sentence, and chunks lose important context. For example, a chunk might not include the section header that would explain what the content is actually about.

The solution is to add overlap between chunks. Each chunk includes some characters from neighboring chunks, ensuring better context preservation and avoiding abrupt cutoffs.

Here's a basic implementation of character-based chunking with overlap:
def chunk_by_char(text, chunk_size=150, chunk_overlap=20):
chunks = []
start_idx = 0
while start_idx < len(text):
end_idx = min(start_idx + chunk_size, len(text))
chunk_text = text[start_idx:end_idx]
chunks.append(chunk_text)
start_idx = (
end_idx - chunk_overlap if end_idx < len(text) else len(text)
)
return chunksStructure-Based Chunking
Structure-based chunking leverages the natural organization of your documents. If you're working with markdown files, you can split on headers. For other formats, you might split on paragraphs or other structural elements.

This approach works beautifully when you have guarantees about document structure. For markdown documents, you can split on section headers:
import re
def chunk_by_section(document_text):
pattern = r'\n## '
return re.split(pattern, document_text)The major limitation is that many documents don't have consistent structure. Plain text files, PDFs, or user-uploaded documents might not have clear structural markers to split on.
Semantic-Based Chunking
Semantic-based chunking is the most sophisticated approach. It analyzes the meaning and relationships between sentences to group related content together. This typically involves:
- Breaking text into sentences
- Using NLP techniques to measure semantic similarity
- Grouping related sentences into coherent chunks
While this can produce the highest quality chunks, it's computationally expensive and more complex to implement. For most applications, the simpler approaches work well enough.
Practical Implementation
Here's a sentence-based chunking function that offers a good middle ground:
def chunk_by_sentence(text, max_sentences_per_chunk=5, overlap_sentences=1):
sentences = re.split(r'(?<=[.!?])\s+', text)
chunks = []
start_idx = 0
while start_idx < len(sentences):
end_idx = min(start_idx + max_sentences_per_chunk, len(sentences))
current_chunk = sentences[start_idx:end_idx]
chunks.append(' '.join(current_chunk))
start_idx += max_sentences_per_chunk - overlap_sentences
if start_idx < 0:
start_idx = 0
return chunksChoosing the Right Strategy
Your choice of chunking strategy depends entirely on your specific use case:
- Consistent document structure: Use structure-based chunking for the cleanest results
- Mixed document types: Sentence-based chunking often works well
- Code or technical content: Character-based chunking is most reliable
- Unknown document formats: Character-based chunking is your safest bet
Remember that chunking is often an iterative process. Start with a simple approach, test it with your specific documents and use cases, then refine based on the results. The "best" chunking strategy is the one that works reliably for your particular data and requirements.