Loading
Loading

After extracting text chunks from a document, the next step in a RAG pipeline is finding which chunks are most relevant to a user's question. This is essentially a search problem - you need to look through all your chunks and identify the ones that relate to what the user is asking about.

The question "How many bugs did engineers fix this year?" and chunks feed a prompt with user_question and report tags.

The most common approach for finding relevant chunks is semantic search. Unlike traditional keyword-based search, semantic search uses text embeddings to understand the actual meaning of both the user's question and each text chunk. This allows the system to find conceptually related content even when the exact words don't match.

"How many bugs did engineers fix this year?" above a medical chunk that says "bug" and a software one on infection vectors.

What Are Text Embeddings?

A text embedding is a numerical representation of the meaning contained in some text. Think of it as converting words and sentences into a format that computers can work with mathematically.

An embedding model turns each of "I'm very happy today!", "That movie wasn't great" and "abcd" into a list of numbers.

Here's how the process works:

  • You feed text into an embedding model
  • The model outputs a long list of numbers (the embedding)
  • Each number ranges from -1 to +1
  • These numbers represent different qualities or features of the input text

Understanding the Numbers

Each number in an embedding is essentially a "score" for some quality of the input text. However, here's the important caveat: we don't actually know what each specific number represents.

Arrows label embedding numbers: how "happy" or "formal" the text is and how much it mentions fruit, oceans or driving.

While it's helpful to imagine that one number might represent "how happy the text is" and another might represent "how much the text talks about oceans," these are just conceptual examples. The embedding model learns these features during training, but they're not explicitly labeled or interpretable to us.

Despite this opacity, embeddings are incredibly powerful because they capture semantic meaning in a way that allows for mathematical comparison between different pieces of text.

Embeddings on Vertex AI

Claude can't generate embeddings directly. Instead, you need to use a specialized embedding model. On Vertex AI, the model we'll use is called text-embedding-005.

Three inputs, "I'm very happy today!", "That movie wasn't great" and "abcd", each becoming a list of numbers.

Implementation

To work with embeddings on Vertex AI, you'll need to install the Google GenAI SDK:

bash
pip install google-genai

Here's the basic setup for generating embeddings:

python
from google import genai

client = genai.Client(
    project="YOUR_PROJECT_ID", 
    location="global", 
    vertexai=True
)

def generate_embedding(text):
    response = client.models.embed_content(
        model="text-embedding-005", 
        contents=text
    )
    
    if not response.embeddings:
        return []
    
    return [e.values for e in response.embeddings]

When you run this function with a text chunk, you'll get back a list of floating-point numbers representing the semantic meaning of that text. These embeddings form the foundation for implementing semantic search in your RAG system.

The next step is understanding how to use these embeddings to actually find the most relevant chunks for a user's question, which involves comparing embeddings mathematically to determine similarity.