Loading
Loading

When working with Claude's tool calling capabilities, you might notice that Claude can include multiple tool use blocks in a single assistant message. This allows Claude to run several tools in parallel rather than making separate requests for each one. However, getting Claude to actually do this consistently can be challenging in practice.

The Problem with Multiple Tool Calls

Let's say you ask Claude to set two reminders for the same date. Theoretically, Claude should be able to send back a single response containing two tool use blocks - one for each reminder. But in reality, Claude often sends separate responses instead.

The ideal exchange: one assistant message with two set_reminder tool uses for Jan 1, "Taxes due" and "Doctors appointment".

What typically happens is Claude makes the first tool call, waits for the result, then makes the second tool call in a follow-up message. This creates unnecessary back-and-forth communication when the operations could have been done simultaneously.

Claude answers the two-reminder request from our server with one batch_tool call: set_reminder for "Dr appt" and "Taxes due".

The Batch Tool Solution

The solution is to implement a "batch tool" - a special tool that accepts a list of other tool calls to execute simultaneously. This is essentially a workaround that tricks Claude into making multiple tool calls at once.

Claude answers the two-reminder request from our server with one batch_tool call: set_reminder for "Dr appt" and "Taxes due".

Here's how it works:

  • You define a batch tool schema that tells Claude it can run multiple other tools in parallel
  • Instead of calling tools directly, Claude calls the batch tool with a list of tool invocations
  • Your code processes this list and executes each tool call
  • You return the combined results back to Claude

Implementing the Batch Tool Schema

The batch tool schema defines how Claude should structure its requests when it wants to run multiple tools:

python
batch_tool_schema = {
    "name": "batch_tool",
    "description": "Invoke multiple other tool calls simultaneously",
    "input_schema": {
        "type": "object",
        "properties": {
            "invocations": {
                "type": "array",
                "description": "The tool calls to invoke",
                "items": {
                    "type": "object",
                    "properties": {
                        "name": {
                            "type": "string",
                            "description": "The name of the tool to invoke"
                        },
                        "arguments": {
                            "type": "object",
                            "description": "The arguments to pass to the tool"
                        }
                    }
                }
            }
        }
    }
}

Processing Batch Tool Calls

When Claude uses the batch tool, you need to process the list of invocations and execute each one. Here's the implementation:

python
def run_batch(invocations=[]):
    batch_output = []
    
    for invocation in invocations:
        name = invocation["name"]
        args = invocation["arguments"]
        
        tool_output = run_tool(name, args)
        
        batch_output.append({
            "tool_name": name,
            "output": tool_output
        })
    
    return batch_output

You'll also need to update your main tool routing function to handle batch tool calls:

python
def run_tool(tool_name, tool_input):
    if tool_name == "get_current_datetime":
        return get_current_datetime(**tool_input)
    elif tool_name == "add_duration_to_datetime":
        return add_duration_to_datetime(**tool_input)
    elif tool_name == "set_reminder":
        return set_reminder(**tool_input)
    elif tool_name == "batch_tool":
        return run_batch(**tool_input)

Results

With the batch tool implemented, Claude is much more likely to group related operations together. Instead of making separate requests for each reminder, Claude will use the batch tool to set both reminders simultaneously.

The conversation flow becomes much cleaner - one request from the user, one response from Claude with the batch tool call, and one follow-up with all the results. This reduces latency and makes your application more efficient.

While it might seem like a workaround (and it is), the batch tool pattern is an effective way to encourage Claude to think about operations that can be parallelized and execute them more efficiently.