Loading
Loading

Now that we've covered the basics of RAG, text chunking, and embeddings, let's walk through the complete RAG pipeline step by step. This detailed example will show you exactly how all the pieces fit together in a real implementation.

Step 1: Chunk Your Source Text

First, we take our source document and break it into manageable chunks. For this example, we'll use two simple text sections:

  • Section 1: Medical Research - "This year saw significant strides in our understanding of XDR-47, a 'bug' we have not seen before."
  • Section 2: Software Engineering - "This division dedicated significant effort to studying various infection vectors in our distributed systems"

Step 2: Generate Embeddings

Next, we convert each text chunk into numerical embeddings. To make this easier to understand, let's imagine we have a perfect embedding model that always returns exactly two numbers, and we know what each number represents:

Two text chunks pass through an imaginary embedding model, with arrows marking the medical and software engineering numbers.

In our imaginary model:

  • First number: How much the text talks about medicine
  • Second number: How much the text talks about software engineering

So our medical research section gets [0.97, 0.34] - very medical, somewhat software-related due to the word "bug". The software engineering section gets [0.30, 0.97] - very software-focused, but "infection vectors" has medical connotations.

Normalization

Before storing these embeddings, they go through a normalization process that scales each vector to have a magnitude of 1.0. This is typically handled automatically by your embedding API, but it's important to understand it happens.

Unit circle with medicine and software axes and arrows of length 1.0 to Medical Research and Software Engineering.

After normalization, our embeddings become [0.944, 0.331] and [0.295, 0.955]. We can visualize these on a unit circle where both points lie exactly on the circle's edge.

Medical Research embedding "0.944, 0.331" and Software Engineering embedding "0.295, 0.955" feed into a vector database.

Step 3: Store in Vector Database

The normalized embeddings get stored in a vector database - a specialized database optimized for storing, comparing, and searching through long lists of numbers like our embeddings.

The user question embedded by the imaginary embedding model as 0.1 for the medical field and 0.89 for software engineering.

At this point, we pause. All the work so far has been preprocessing that happens ahead of time. Now we wait for a user to submit a query.

Step 4: Process User Query

When a user asks a question like "I'm curious about the company. In particular, what did the software engineering dept do this year?", we run their query through the same embedding model.

Embed user query stage, with the query embedding annotated "Company kind of medicine related, but focused on software".

This query gets embedded as [0.1, 0.89] - low medical score, high software engineering score. After normalization, it becomes [0.112, 0.993].

Step 5: Find Similar Embeddings

Now we ask the vector database: "Find the stored embedding that's closest to this user query embedding." The database returns the software engineering section because it's the most similar.

Unit circle of medicine versus software: the user query vector lies beside Software Engineering, far from Medical Research.

But how does the database determine "closest"? It uses cosine similarity.

Cosine Similarity

The vector database calculates the cosine of the angle between vectors to measure similarity. This gives us a number between -1 and 1:

Cosine similarity slide where the user query vector scores 0.983 with Software Engineering and 0.398 with Medical Research.

  • 1.0 = vectors point in exactly the same direction (very similar)
  • 0.0 = vectors are perpendicular (unrelated)
  • -1.0 = vectors point in opposite directions (very different)

In our example:

  • User query vs Software Engineering: cosine similarity = 0.983 (very similar!)
  • User query vs Medical Research: cosine similarity = 0.398 (less similar)

Cosine Distance

You'll often see "cosine distance" in vector database documentation. This is simply 1 - cosine similarity, which flips the scale so that smaller numbers mean more similar:

  • 0.0 = very similar
  • 1.0 = perpendicular
  • 2.0 = completely opposite

Step 6: Build the Final Prompt

Finally, we take the user's question and the most relevant text chunk (software engineering section) and combine them into a prompt for Claude:

The question "How many bugs did engineers fix this year?" and the software engineering chunk feeding the prompt for Claude.

Answer the user's question about the financial document.

<user_question>
How many bugs did engineers fix this year?
</user_question>

<report>
## Section 2: Software Engineering
This division dedicated significant effort to studying various infection vectors in our distributed systems
</report>

And that's the complete RAG pipeline! The system successfully found the most relevant context for the user's software engineering question and provided it to Claude for generating an informed response.

This process happens automatically every time a user submits a query, allowing Claude to answer questions based on your specific documents rather than just its general training knowledge.