Loading
Loading

When building MCP servers, you need a way to test your functionality without connecting to a full application. The Python MCP SDK includes a built-in browser-based inspector that lets you debug and test your server in real-time.

Starting the Inspector

First, make sure your Python environment is activated (check your project's README for the exact command). Then run the inspector with:

bash
mcp dev mcp_server.py

This starts a development server and gives you a local URL (typically on port 6277) to access the inspector in your browser.

Terminal output: proxy server listening on port 6277 and MCP Inspector is up and running at http://127.0.0.1:6274.

Using the Inspector Interface

The pictures here and the video show version 1 of the inspector, but mcp dev now starts version 2, which needs Node.js 22.19 or later. In version 2, you turn on the switch on your server's card instead of clicking "Connect", the Tools tab lists your tools without a "List Tools" button, and "Run Tool" is called "Execute Tool".

The MCP inspector before connecting, with standard input/output transport, a "Connect" button and status "Disconnected".

After clicking "Connect" to start your MCP server, you'll see a navigation bar with sections for:

  • Resources
  • Prompts
  • Tools
  • Other server capabilities

Testing Your Tools

The Tools section is where you'll spend most of your debugging time. Click "List Tools" to see all the tools your server provides.

MCP Inspector Tools tab after clicking "List Tools", listing read_doc_contents and edit_document with a description of each.

When you select a tool, the right panel shows its details and provides input fields for testing. For example, to test the read_doc_contents tool:

  1. Select the tool from the list
  2. Enter a document ID (like "deposition.md")
  3. Click "Run Tool"
  4. Check the results for success and expected output

MCP Inspector Tools tab listing the read_doc_contents and edit_document tools, with a doc_id field and Run Tool button.

Testing Tool Interactions

You can test multiple tools in sequence to verify they work together correctly. For instance, after using the edit_document tool to modify content:

MCP Inspector edit_document form with doc_id deposition.md, old_str "This" and new_str "A report", and Tool Result: Success.

Run the read_doc_contents tool again with the same document ID to confirm your changes were applied:

MCP inspector: read_doc_contents on "deposition.md" shows Tool Result Success and text starting "A report deposition covers".

Development Workflow

The inspector creates an efficient development loop:

  • Make changes to your MCP server code
  • Test individual tools with various inputs
  • Verify tool interactions work as expected
  • Debug issues without needing a full application setup

This browser-based testing environment is essential for MCP server development. It saves time by letting you catch issues early and verify functionality before integrating with Claude or other applications.