Loading
Loading

Claude includes a built-in web search tool that lets it search the internet for current or specialized information to answer user questions. Unlike other tools where you need to provide the implementation, Claude handles the entire search process automatically - you just need to provide a simple schema to enable it.

Our server asks about the latest quantum computing developments, then Claude searches the web and answers from three results.

Setting Up the Web Search Tool

To use the web search tool, you create a schema object with these required fields:

python
web_search_schema = {
    "type": "web_search_20250305",
    "name": "web_search", 
    "max_uses": 5
}

The max_uses field limits how many searches Claude can perform. Claude might do follow-up searches based on initial results, so this prevents excessive API calls.

How It Works

When you include the web search schema in your tools list, Claude will automatically decide when to search based on your question. For example, asking "What's the best exercise for gaining leg muscle?" might trigger a search for current fitness research.

The response contains several types of blocks:

  • TextBlock - Claude's explanation of what it's doing
  • ServerToolUseBlock - Shows the exact search query Claude used
  • WebSearchToolResultBlock - Contains the search results
  • WebSearchResultBlock - Individual search results with titles and URLs
  • CitationsWebSearchResultLocation - Specific text citations supporting Claude's statements

Restricting Search Domains

You can limit searches to specific domains using the allowed_domains field. This is particularly useful when you want authoritative sources:

python
web_search_schema = {
    "type": "web_search_20250305",
    "name": "web_search",
    "max_uses": 5,
    "allowed_domains": ["nih.gov"]
}

This ensures Claude only searches trusted domains like government health sites instead of random fitness blogs with potentially unreliable information.

Rendering Search Results

The response structure is designed for rich UI rendering. You typically:

  • Display text blocks as regular content
  • Show web search results as a reference list at the top
  • Render citations inline with links back to source material
  • Highlight cited text to show how Claude supports its statements

This creates a transparent experience where users can verify Claude's sources and understand how it arrived at its conclusions. The citation system helps build trust by showing the evidence behind Claude's responses.