Loading
Loading

When building AI applications with Claude, you'll often need to give it access to real-time information or the ability to perform actions. This is where tool functions come in - they're Python functions that Claude can call when it needs additional data to help users.

Claude needs to know the current date and time, isn't perfect with date time addition, and we need a way to set a reminder.

The image above shows three essential tools we'll be implementing: getting the current date/time, adding duration to dates, and setting reminders. Let's start with the first one.

What Are Tool Functions?

A tool function is a plain Python function that gets executed automatically when Claude determines it needs extra information to complete a task. For example, if a user asks "What time is it?", Claude would call your date/time tool to get the current time.

The get_weather function: it raises a ValueError if location is empty, then calls a weather API and returns JSON.

Here's an example of a weather tool function. Notice how it validates inputs and provides clear error messages - these are key best practices we'll follow.

Best Practices for Tool Functions

When writing tool functions, keep these guidelines in mind:

  • Use descriptive names: Both your function name and parameter names should clearly indicate their purpose
  • Validate inputs: Always check that required parameters are present and valid
  • Provide meaningful error messages: If Claude gets an error, it might try calling your function again with corrected parameters

The error handling is particularly important because Claude can learn from failures. If you return a clear error message like "Location cannot be empty", Claude might retry the function call with a proper location value.

Building Your First Tool Function

Let's create a function to get the current date and time. This function will accept a format string to control how the date appears:

python
from datetime import datetime

def get_current_datetime(date_format="%Y-%m-%d %H:%M:%S"):
    if not date_format:
        raise ValueError("date_format cannot be empty")
    return datetime.now().strftime(date_format)

The default format string "%Y-%m-%d %H:%M:%S" produces output like "2024-03-15 14:30:45". You can customize this by passing different format strings:

python
# Get just the time
get_current_datetime("%H:%M")  # Returns "14:30"

# Get a different date format  
get_current_datetime("%B %d, %Y")  # Returns "March 15, 2024"

Input Validation

The validation check if not date_format: ensures we don't try to format a date with an empty string. While Claude rarely makes this mistake, providing clear error messages helps the AI understand what went wrong and how to fix it.

When Claude encounters an error, it sees the exact error message. This feedback loop allows Claude to adjust its approach and try again with corrected parameters.

Next Steps

This tool function is just the first step. Next, you'll need to create a JSON schema that describes this function to Claude, then integrate it into your chat system. The function itself is straightforward Python - the complexity comes in properly connecting it to Claude's tool-calling system.