Loading
Loading

After writing your tool function, the next step is creating a JSON schema that tells Claude what arguments your function expects and how to use it. This schema acts as documentation that Claude reads to understand when and how to call your tools.

Understanding JSON Schema

JSON Schema isn't specific to AI or tool calling - it's a widely-used data validation specification that's been around for years. The AI community adopted it because it's a convenient way to describe function parameters and validate data.

JSON schema for a get_weather tool: input_schema is an object with a required string property "location".

The complete tool specification has three main parts:

  • name - The function name (like "get_weather")
  • description - What the tool does and when to use it
  • input_schema - The actual JSON schema describing the arguments

Writing Effective Descriptions

Annotated get_weather tool schema with name, description and an input_schema describing a required location string.

The description field is crucial for helping Claude understand your tool. Follow these best practices:

  • Explain what the tool does, when to use it, and what it returns
  • Aim for 3-4 sentences
  • Provide detailed descriptions for each argument as well

The input_schema section describes your function's parameters using standard JSON Schema format, including type information and detailed descriptions for each argument.

The Easy Way: Let Claude Write Your Schema

Instead of writing JSON schemas from scratch, you can use Claude itself to generate them. Here's the process:

  1. Copy your tool function
  2. Go to Claude and ask it to write a JSON schema for tool calling
  3. Include the Anthropic documentation on tool use as context
  4. Let Claude generate a properly formatted schema following best practices

Claude.ai new chat with the prompt and get_current_datetime function in the message box, and a tool use documentation tab.

The prompt should be something like: "Write a valid JSON schema spec for the purposes of tool calling for this function. Follow the best practices listed in the attached documentation."

Implementing the Schema in Code

Once Claude generates your schema, copy it into your code file. Use a consistent naming pattern like function_name_schema to keep things organized:

python
get_current_datetime_schema = {
    "name": "get_current_datetime",
    "description": "Returns the current date and time formatted according to the specified format",
    "input_schema": {
        "type": "object",
        "properties": {
            "date_format": {
                "type": "string",
                "description": "A string specifying the format of the returned datetime. Uses Python's strftime format codes.",
                "default": "%Y-%m-%d %H:%M:%S"
            }
        },
        "required": []
    }
}

Adding Type Safety

For better type checking, import and use the ToolParam type from the Anthropic library:

python
from anthropic.types import ToolParam

get_current_datetime_schema = ToolParam({
    # your schema dictionary here
})

This isn't strictly necessary for functionality, but it prevents type errors when you use the schema later in your code.

The combination of a well-written tool function and a detailed JSON schema gives Claude everything it needs to understand and properly use your tools in conversations.