Loading
Loading

Adding multiple tools to your Claude implementation becomes straightforward once you have the core tool-handling infrastructure in place. This tutorial shows how to integrate additional tools by following a simple pattern.

The three tools we need: get the current date time, add duration to date time and set a reminder, described below.

The Tools We're Adding

We need three main capabilities for our reminder system:

  • Get current date time - Claude needs to know the current date and time
  • Add duration to date time - Claude isn't perfect with date time addition
  • Set a reminder - Need a way to set a reminder

The good news is that most of the implementation work is already done. The add_duration_to_datetime function handles various time units (seconds, minutes, hours, days, weeks, months) and returns properly formatted datetime strings.

Notebook defining set_reminder, which prints the timestamp and content, then the start of add_duration_to_datetime_schema.

The set_reminder function is a simple placeholder that prints out confirmation details rather than actually setting system reminders.

Adding Tools to the Conversation

The process follows the same pattern we established earlier. First, update the run_conversation function to include the new tool schemas:

python
response = chat(messages, tools=[
    get_current_datetime_schema,
    add_duration_to_datetime_schema,
    set_reminder_schema
])

Notebook cell where run_tool handles only get_current_datetime and run_tools calls it for each "tool_use" block in a message.

This tells Claude about all available tools it can use during the conversation.

Handling Tool Execution

Next, update the run_tool function to handle the new tool calls:

python
def run_tool(tool_name, tool_input):
    if tool_name == "get_current_datetime":
        return get_current_datetime(**tool_input)
    elif tool_name == "add_duration_to_datetime":
        return add_duration_to_datetime(**tool_input)
    elif tool_name == "set_reminder":
        return set_reminder(**tool_input)

Notebook cell with the run_tool function shown above, then the start of run_tools, which collects tool_use blocks.

The pattern is consistent: check the tool name, call the corresponding function with the provided input, and return the result.

Testing Multiple Tool Usage

Let's test with a complex request that requires multiple tools: "Set a reminder for my doctors appointment. Its 177 days after Jan 1st, 2050."

This request forces Claude to:

  1. Calculate the date 177 days after January 1st, 2050
  2. Set a reminder for that calculated date

Notebook output in which set_reminder prints "Setting the following reminder for 2050-06-27T00:00:00: Doctor's appointment".

Claude handles this by first explaining what it needs to do, then using the add_duration_to_datetime tool to calculate June 27, 2050, and finally calling set_reminder with the correct date.

Understanding the Message Flow

Looking at the conversation history reveals how Claude manages multiple tools in a single response. The assistant message contains both a text block explaining the process and a tool use block for the first calculation.

Messages list with the add_duration_to_datetime call, its result "Monday, June 27, 2050 12:00:00 AM", then set_reminder.

After receiving the tool result, Claude continues with another message containing both text and another tool use block for setting the reminder. This demonstrates how Claude can chain multiple tool calls together to complete complex tasks.

Key Takeaways

Once you have the basic tool infrastructure set up, adding new tools follows a simple three-step process:

  • Add the tool schema to the tools list in run_conversation
  • Add a case for the new tool in the run_tool function
  • Implement the actual tool function

The framework handles all the message passing, tool result formatting, and conversation flow automatically. This makes it easy to build sophisticated AI assistants that can perform multiple related tasks in sequence.